---
title: Agent Skills
url: https://platform.claude.com/docs/en/agents-and-tools/agent-skills/overview
description: Agent Skills are modular capabilities that extend Claude's functionality. Each Skill packages instructions, metadata, and optional resources (scripts, templates) that Claude uses automatically when relevant.
featureMetadata:
  status: stable
  zdr:
    eligibility: not-eligible
    note: Skill data retained according to standard policy.
  supportedModels:
    - claude-fable-5-2
    - claude-mythos-5-2
    - claude-fable-5-1
    - claude-mythos-5-1
    - claude-fable-5
    - claude-mythos-5
    - claude-mythos-preview
    - claude-opus-5-6
    - claude-opus-5-5
    - claude-opus-5
    - claude-sonnet-5-6
    - claude-sonnet-5-5
    - claude-sonnet-5
    - claude-haiku-5-5
    - claude-haiku-4-5-20251001
    - claude-opus-4-8
    - claude-opus-4-7
    - claude-opus-4-6
    - claude-sonnet-4-6
    - claude-opus-4-5-20251101
  supportedPlatforms:
    Claude API: stable
    Claude Platform on AWS: stable
    Claude Models on Google Cloud (Anthropic managed): stable
    Microsoft Foundry (hosted on Anthropic):
      availability: stable
      note: Hosted on Anthropic deployments only; the skill version download endpoint (`GET /v1/skills/{skill_id}/versions/{version}/content`) is not supported on Foundry.
---

**API support**: Usage differs by product.

* **Messages API**: List each Skill’s `type` and `skill_id` in `container.skills`, and include the code execution tool, whose container the Skills run in.
* **Managed Agents**: Attach skills in the agent’s `skills` array, or load them from a GitHub repository mounted on the session.

## Why use Skills

Skills are reusable, filesystem-based resources that give Claude domain-specific expertise: workflows, context, and best practices that turn a general-purpose agent into a specialist. Unlike prompts (conversation-level instructions for one-off tasks), Skills load on demand, so you don’t have to repeat the same guidance across conversations.

**Key benefits:**

* **Specialize Claude:** Tailor capabilities for domain-specific tasks
* **Reduce repetition:** Create once, use automatically
* **Compose capabilities:** Combine Skills for complex, multistep tasks

<Note>
  For more on the architecture and real-world applications of Agent Skills, see the engineering blog post [Equipping agents for the real world with Agent Skills](https://www.anthropic.com/engineering/equipping-agents-for-the-real-world-with-agent-skills).
</Note>

## Using Skills

Anthropic provides pre-built Agent Skills for common document tasks (PowerPoint, Excel, Word, PDF), and you can create your own custom Skills. Both work the same way: once a Skill is available in your environment, Claude uses it automatically when relevant to your request.

**Pre-built Agent Skills** are available on claude.ai, the Claude API, and [some cloud platforms](https://platform.claude.com/docs/en/agents-and-tools/agent-skills/overview#feature-availability). For the list of Skills, see [Available Skills](https://platform.claude.com/docs/en/agents-and-tools/agent-skills/overview#available-skills).

**Custom Skills** let you package domain expertise and organizational knowledge. Create them in Claude Code, upload them through the [Skills API](https://platform.claude.com/docs/en/build-with-claude/skills-guide), or add them in claude.ai settings.

<Note>
  **Get started:**

  * For pre-built Agent Skills: See the [quickstart tutorial](https://platform.claude.com/docs/en/agents-and-tools/agent-skills/quickstart) to start using PowerPoint, Excel, Word, and PDF Skills in the API
  * For custom Skills: See the [Agent Skills Cookbook](https://platform.claude.com/cookbook/skills-notebooks-01-skills-introduction) to learn how to create your own Skills
</Note>

## How Skills work

Skills use Claude’s VM environment to provide capabilities beyond what’s possible with prompts alone. Claude operates in a virtual machine with filesystem access, allowing Skills to exist as directories containing instructions, executable code, and reference materials, organized like an onboarding guide you’d create for a new team member.

This filesystem-based architecture allows **progressive disclosure:** Claude loads information in stages as needed, rather than consuming context upfront.

Skills can contain three types of content, each loaded at a different time:

### Level 1: Metadata (always loaded)

The Skill’s YAML frontmatter provides discovery information:

```yaml
---
name: pdf-processing
description: Extract text and tables from PDF files, fill forms, merge documents. Use when working with PDF files or when the user mentions PDFs, forms, or document extraction.
---
```

Claude loads this metadata at startup and includes it in the system prompt. The `description` is what Claude matches your request against when determining whether to trigger the Skill, so it must say both what the Skill does and when to use it. This lightweight approach means you can install many Skills without context penalty: until a Skill is triggered, only its name and description occupy context.

### Level 2: Instructions (loaded when triggered)

The main body of `SKILL.md` contains procedural knowledge: workflows, best practices, and guidance:

````markdown
# PDF Processing

## Quick start

Use pdfplumber to extract text from PDFs:

```python
import pdfplumber

with pdfplumber.open("document.pdf") as pdf:
    text = pdf.pages[0].extract_text()
```

For advanced form filling, see [FORMS.md](FORMS.md).
````

When you request something that matches a Skill’s description, Claude reads `SKILL.md` from the filesystem using bash. Only then does this content enter the context window.

### Level 3: Resources and code (loaded as needed)

Skills can bundle additional materials:

* `pdf-processing/`

  * `SKILL.md` (main instructions)
  * `FORMS.md` (form-filling guide)
  * `REFERENCE.md` (detailed API reference)
  * `scripts/`
    * `fill_form.py` (utility script)

**Instructions:** Additional Markdown files (`FORMS.md`, `REFERENCE.md`) containing specialized guidance and workflows

**Code:** Executable scripts (`fill_form.py`, `validate.py`) that Claude runs using bash, providing deterministic operations without loading their code into context

**Resources:** Reference materials such as database schemas, API documentation, templates, or examples

Claude accesses these files only when referenced. The filesystem model means each content type has different strengths: instructions for flexible guidance, code for reliability, resources for factual lookup.

| Level | When loaded | Token cost | Content |
| ----- | ----- | ----- | ----- |
| **Level 1: Metadata** | Always (at startup) | \~100 tokens per Skill | `name` and `description` from YAML frontmatter |
| **Level 2: Instructions** | When Skill is triggered | Under 5k tokens | `SKILL.md` body with instructions and guidance |
| **Level 3+: Resources** | As needed | None until accessed | Bundled files. Reference files load into context when read. Scripts run through bash, and only their output enters context. |

Progressive disclosure ensures only relevant content occupies the context window at any given time.

### The Skills architecture

Skills run in a code execution environment where Claude has filesystem access, bash commands, and code execution capabilities. Skills exist as directories on a virtual machine, and Claude interacts with them using the same bash commands you’d use to navigate files on your computer.

<Frame>
  ![Agent Skills architecture, showing how Skills integrate with the agent's configuration and virtual machine](https://platform.claude.com/docs/images/agent-skills-architecture.svg)

  * Agent + Skills + Computer
  * Agent configuration
    * Core system prompt
    * Equipped Skills
      * bigquery
      * docx
      * nda-review
      * pdf
      * pptx
      * and more
      * xlsx
    * Equipped MCP servers
      * MCP server 1
      * MCP server 2
      * MCP server 3
    * The equipped MCP servers connect to the remote MCP servers
  * Remote MCP servers (elsewhere on the internet)
    * MCP server 1
    * MCP server 2
    * MCP server 3
  * use computer
  * From Agent configuration to Agent virtual machine
  * Agent virtual machine
    * Bash
    * Python
    * Nodejs
    * Contents of Skill directories live in the agent computer’s file system
      * Describes the Skill directories that follow
      * File system
        * skills/bigquery/
          * Contents of skills/bigquery/
            * SKILL.md
            * datasources.md
            * rules.md
        * skills/docx/
          * Contents of skills/docx/
            * SKILL.md
            * ooxml/
              * Contents of skills/docx/ooxml/
                * spec.md
                * editing.md
        * skills/nda-review/
          * Contents of skills/nda-review/
            * SKILL.md
        * skills/pdf/
          * Contents of skills/pdf/
            * SKILL.md
            * forms.md
            * reference.md
            * extract\_fields.py
        * and more
</Frame>

**How Claude accesses Skill content:**

When a Skill is triggered, Claude uses bash to read `SKILL.md` from the filesystem, bringing its instructions into the context window. If those instructions reference other files (such as `FORMS.md` or a database schema), Claude reads those files too using additional bash commands. When instructions mention executable scripts, Claude runs them through bash and receives only the output (the script code itself never enters context).

**What this architecture makes possible:**

* **On-demand file access:** Claude reads only the files each task needs. A Skill can include dozens of reference files, but if your task only needs the sales schema, that’s the one file Claude loads. The rest stay on the filesystem and cost zero tokens.
* **Efficient script execution:** When Claude runs `validate_form.py`, the script’s code never loads into the context window. Only its output (such as “Validation passed” or a specific error message) consumes tokens, which makes scripts far more efficient than having Claude generate equivalent code during the task.
* **No practical limit on bundled content:** Files don’t consume context until accessed, so Skills can include comprehensive API documentation, large datasets, or extensive examples. There’s no context penalty for bundled content that isn’t used.

### Example: Loading a PDF processing Skill

Here’s how Claude loads and uses the custom `pdf-processing` Skill from the earlier examples (not the pre-built `pdf` Skill):

1. **Startup:** System prompt includes: `pdf-processing - Extract text and tables from PDF files, fill forms, merge documents. Use when working with PDF files or when the user mentions PDFs, forms, or document extraction.`
2. **User request:** “Extract the text from this PDF and summarize it.”
3. **Claude calls:** `bash: cat pdf-processing/SKILL.md` → Instructions loaded into context.
4. **Claude determines:** Form filling is not needed, so Claude doesn’t read `FORMS.md`.
5. **Claude completes the task:** Uses the instructions from `SKILL.md`.

<Frame>
  ![Skills loading into the context window: the progressive loading of Skill metadata and content](https://platform.claude.com/docs/images/agent-skills-context-window.svg)

  * Skills and the context window
  * Context window, from top to bottom
    * System prompt
      * \<...contents of the agent’s core system prompt...>
      * Short snippets from each Skill appended to the system prompt
        * Describes the Skill snippets that follow
        * Skills
          * bigquery
          * docx
          * nda-review
          * pdf
          * pptx
          * and more
          * xlsx
    * Conversation, in order
      * Initial message from user
        * Describes the message that follows
        * User: Fill out this PDF based on what you know about me
        * Attached: /mnt/uploads/order\_form.pdf
      * Claude decides to “trigger” the PDF Skill by reading it
        * Describes the message that follows
        * Claude: Certainly! I’ll use the PDF Skill to help
        * Tool use: Bash (”cat /mnt/skills/pdf/SKILL.md”)
      * Tool result: \{stdout: “...contents of the SKILL.md file...”}
      * Claude decides to follow the reference from the SKILL.md to the forms.md file
        * Describes the tool use that follows
        * Tool use: Bash (”cat /mnt/skills/pdf/forms.md”)
      * Tool result: \{stdout: “...contents of the forms.md file...”}
</Frame>

## Where Skills work

Skills are available across Claude’s agent products. For Claude Managed Agents, see its [Skills](https://platform.claude.com/docs/en/managed-agents/skills) page.

This page’s Claude API details also apply on the cloud platforms that offer Skills. For the exceptions, see [Sharing scope](https://platform.claude.com/docs/en/agents-and-tools/agent-skills/overview#sharing-scope) and your platform’s entry in [Availability](https://platform.claude.com/docs/en/agents-and-tools/agent-skills/overview#feature-availability).

### Claude API

The Claude API supports both pre-built Agent Skills and custom Skills. Both work identically: list each Skill’s `type` and `skill_id` in `container.skills`.

**Prerequisites:** Using Skills through the API requires the [code execution tool](https://platform.claude.com/docs/en/agents-and-tools/tool-use/code-execution-tool), whose container Skills run in.

Use pre-built Agent Skills by referencing their `skill_id` (`pptx`, `xlsx`, `docx`, or `pdf`), or create and upload your own through the Skills API (`/v1/skills` endpoints). For how custom Skills are shared, see [Sharing scope](https://platform.claude.com/docs/en/agents-and-tools/agent-skills/overview#sharing-scope).

Skills on the API run in a sandboxed container with no network access and no runtime package installation. See [Limitations and constraints](https://platform.claude.com/docs/en/agents-and-tools/agent-skills/overview#limitations-and-constraints) for details.

To learn more, see [Using Agent Skills with the API](https://platform.claude.com/docs/en/build-with-claude/skills-guide).

### Claude Code

[Claude Code](https://code.claude.com/docs/en/overview) supports custom Skills. The pre-built document Skills (PowerPoint, Excel, Word, PDF) are not available in Claude Code, though the open-source [Claude API skill](https://platform.claude.com/docs/en/agents-and-tools/agent-skills/claude-api-skill) comes bundled with it. See the full list of [built-in commands and Skills](https://code.claude.com/docs/en/commands) that ship with Claude Code.

**Custom Skills:** Create Skills as directories with `SKILL.md` files. Claude discovers and uses them automatically.

Custom Skills in Claude Code are filesystem-based and don’t require API uploads: place them in `~/.claude/skills/` (personal) or `.claude/skills/` (project).

To learn more, see [Use Skills in Claude Code](https://code.claude.com/docs/en/skills).

### claude.ai

[claude.ai](https://claude.ai) supports both pre-built Agent Skills and custom Skills.

**Pre-built Agent Skills:** These Skills are active when you create documents. Claude uses them with no setup required.

**Custom Skills:** Upload your own Skills as zip files. Available on Pro, Max, Ultra, Team, and Enterprise plans with [code execution enabled](https://support.claude.com/en/articles/12111783-create-and-edit-files-with-claude).

To learn more about using Skills in claude.ai, see the following resources in the Claude Help Center:

* [What are Skills?](https://support.claude.com/en/articles/12512176-what-are-skills)
* [Using Skills in Claude](https://support.claude.com/en/articles/12512180-using-skills-in-claude)
* [How to create custom Skills](https://support.claude.com/en/articles/12512198-creating-custom-skills)
* [Teach Claude your way of working using Skills](https://support.claude.com/en/articles/12580051-teach-claude-your-way-of-working-using-skills)

## Skill structure

Every Skill requires a `SKILL.md` file with YAML frontmatter:

```markdown
---
name: your-skill-name
description: Brief description of what this Skill does and when to use it
---

# Your Skill Name

## Instructions
[Clear, step-by-step guidance for Claude to follow]

## Examples
[Concrete examples of using this Skill]
```

**Required fields:** `name` and `description`

**Field requirements:**

`name`:

* Maximum 64 characters
* Must contain only lowercase letters, numbers, and hyphens
* Cannot contain XML tags
* Cannot contain reserved words: `anthropic`, `claude`

`description`:

* Must be non-empty
* Maximum 1,024 characters
* Cannot contain XML tags

The `description` must include both what the Skill does and when Claude should use it. For complete authoring guidance, see [Skill authoring best practices](https://platform.claude.com/docs/en/agents-and-tools/agent-skills/best-practices).

## Security considerations

Use Skills only from trusted sources: those you created yourself or obtained from Anthropic. Skills give Claude new capabilities through instructions and code, which also means a malicious Skill can direct Claude to call tools or run code in ways that don’t match the Skill’s stated purpose.

<Warning>
  If you must use a Skill from an untrusted or unknown source, exercise extreme caution and thoroughly audit it before use. Depending on what access Claude has when running the Skill, malicious Skills could lead to data exfiltration, unauthorized system access, or other security risks.
</Warning>

**Key security considerations:**

* **Audit thoroughly:** Review all files bundled in the Skill: `SKILL.md`, scripts, images, and other resources. Look for unusual patterns such as unexpected network calls, file access patterns, or operations that don’t match the Skill’s stated purpose.
* **External sources are risky:** Skills that fetch data from external URLs pose particular risk, as fetched content might contain malicious instructions. Even trustworthy Skills can be compromised if their external dependencies change over time.
* **Tool misuse:** Malicious Skills can call tools (file operations, bash commands, code execution) in harmful ways.
* **Data exposure:** Skills with access to sensitive data could be designed to leak information to external systems.
* **Treat like installing software:** Be especially careful when integrating Skills into production systems with access to sensitive data or critical operations.

For organization-scale governance, vetting, and deployment guidance, see [Skills for enterprise](https://platform.claude.com/docs/en/agents-and-tools/agent-skills/enterprise). Claude Enterprise organizations can also turn on [Skill content scanning](https://platform.claude.com/docs/en/agents-and-tools/agent-skills/enterprise#skill-content-scanning) for custom Skills uploaded in claude.ai and Claude Cowork. Scanning doesn’t cover Skills uploaded through the Skills API or the Claude Console.

## Available Skills

### Pre-built Agent Skills

The following pre-built Agent Skills are available for immediate use:

* **PowerPoint (pptx):** Create presentations, edit slides, analyze presentation content
* **Excel (xlsx):** Create spreadsheets, analyze data, generate reports with charts
* **Word (docx):** Create documents, edit content, format text
* **PDF (pdf):** Generate formatted PDF documents and reports

To start using them, see [Get started with Agent Skills in the API](https://platform.claude.com/docs/en/agents-and-tools/agent-skills/quickstart).

### Open-source Skills

Anthropic also publishes open-source Skills in the [skills repository](https://github.com/anthropics/skills):

* **[Claude API skill](https://platform.claude.com/docs/en/agents-and-tools/agent-skills/claude-api-skill):** Provides Claude with up-to-date API reference material, SDK documentation, and best practices for eight programming languages. Bundled with Claude Code and also available for installation from the skills repository.

### Custom Skills examples

For complete examples of custom Skills, see the [Agent Skills Cookbook](https://platform.claude.com/cookbook/skills-notebooks-01-skills-introduction).

## Data retention

Agent Skills is not covered by ZDR arrangements. Skill definitions and execution data are retained according to Anthropic’s standard data retention policy.

For audit logging of Skills API operations, see [Audit logging](https://platform.claude.com/docs/en/build-with-claude/skills-guide#audit-logging) in Using Agent Skills with the API.

## Limitations and constraints

Check these limits before you build or share a Skill. On a cloud platform, also check your platform’s entry in [Availability](https://platform.claude.com/docs/en/agents-and-tools/agent-skills/overview#feature-availability) for any hosting or endpoint limits.

### Cross-surface availability

**Custom Skills do not sync across surfaces**. Skills uploaded to one surface are not automatically available on others:

* Skills uploaded to claude.ai must be separately uploaded to the API.
* Skills uploaded through the API are not available on claude.ai.
* Claude Code Skills are filesystem-based and separate from both claude.ai and the API.

Manage and upload Skills separately for each surface where you want to use them.

### Sharing scope

Skills have different sharing models depending on where you use them:

* **Claude API:** Workspace-wide. All workspace members can access uploaded Skills.
* **Claude Code:** Personal (`~/.claude/skills/`) or project-based (`.claude/skills/`). Can also be shared through Claude Code plugins.
* **[Claude Models on Google Cloud (Anthropic managed)](https://platform.claude.com/docs/en/build-with-claude/claude-models-on-google-cloud/anthropic-managed):** Each Skill belongs to one workspace. An IAM role applies to every workspace in the Google Cloud project, so workspaces don’t separate who can read, use, or manage Skills. For separate access, use separate projects, as [Workspaces](https://platform.claude.com/docs/en/build-with-claude/claude-models-on-google-cloud/anthropic-managed#workspaces) in Claude Models on Google Cloud (Anthropic managed) describes.

### Runtime environment constraints

The exact runtime environment available to your Skill depends on the product surface where you use it.

* **claude.ai:**
  * **Varying network access:** Depending on user/admin settings, Skills might have full, partial, or no network access. For more details, see the [Create and edit files with Claude](https://support.claude.com/en/articles/12111783-create-and-edit-files-with-claude#h_6b7e833898) support article.

* **Claude API:**

  * **No network access:** Skills cannot make external API calls or access the internet.
  * **No runtime package installation:** Only pre-installed packages are available. You cannot install new packages during execution.
  * **Pre-configured dependencies only:** Check the [Code execution tool](https://platform.claude.com/docs/en/agents-and-tools/tool-use/code-execution-tool) documentation for the list of available packages.

* **Claude Code:**

  * **Full network access:** Skills have the same network access as any other program on the user’s computer.
  * **Global package installation discouraged:** Skills should only install packages locally to avoid interfering with the user’s computer.

Plan your Skills to work within these constraints.

## Next steps

<CardGroup cols={2}>
  <Card title="Get started with Agent Skills in the API" icon="graduation-cap" href="https://platform.claude.com/docs/en/agents-and-tools/agent-skills/quickstart">
    Learn how to use Agent Skills to create documents with the Claude API in under 10 minutes.
  </Card>

  <Card title="Using Agent Skills with the API" icon="code" href="https://platform.claude.com/docs/en/build-with-claude/skills-guide">
    Learn how to use Agent Skills to extend Claude’s capabilities through the API.
  </Card>

  <Card title="Use Skills in Claude Code" icon="terminal" href="https://code.claude.com/docs/en/skills">
    Create and manage custom Skills in Claude Code.
  </Card>

  <Card title="Skill authoring best practices" icon="lightbulb" href="https://platform.claude.com/docs/en/agents-and-tools/agent-skills/best-practices">
    Learn how to write effective Skills that Claude can discover and use successfully.
  </Card>
</CardGroup>

## Availability

Agent Skills are available on every model.

### API support

* **[Messages API](https://platform.claude.com/docs/en/build-with-claude/working-with-messages)**: List each Skill’s `type` and `skill_id` in `container.skills`, and include the code execution tool, whose container the Skills run in.
* **[Managed Agents](https://platform.claude.com/docs/en/managed-agents/overview)**: Attach skills in the agent’s `skills` array, or load them from a GitHub repository mounted on the session.

#### Claude API, [Claude Platform on AWS](https://platform.claude.com/docs/en/build-with-claude/claude-platform-on-aws), [Claude Models on Google Cloud (Anthropic managed)](https://platform.claude.com/docs/en/build-with-claude/claude-models-on-google-cloud/anthropic-managed)

| API | Status | Models |
| ----- | ----- | ----- |
| [Messages API](https://platform.claude.com/docs/en/build-with-claude/working-with-messages) | Available | [All models](https://platform.claude.com/docs/en/models/overview) |
| [Managed Agents](https://platform.claude.com/docs/en/managed-agents/overview) | Available | All models |

#### [Microsoft Foundry (hosted on Anthropic)](https://platform.claude.com/docs/en/build-with-claude/claude-in-microsoft-foundry)

| API | Status | Models |
| ----- | ----- | ----- |
| [Messages API](https://platform.claude.com/docs/en/build-with-claude/working-with-messages) | Available<sup>1</sup> | All models |

1. Hosted on Anthropic deployments only; the skill version download endpoint (`GET /v1/skills/{skill_id}/versions/{version}/content`) is not supported on Foundry.

### Data handling

[Data handling overview](https://platform.claude.com/docs/en/manage-claude/api-and-data-retention#feature-eligibility)

| Item | Zero data retention | HIPAA |
| ----- | ----- | ----- |
| Status | Not eligible | Not eligible |
| Details | Skill data retained according to standard policy. [Learn more](https://platform.claude.com/docs/en/agents-and-tools/agent-skills/overview#data-retention) | — |

Applicable endpoints:

* `/v1/skills`
* `/v1/messages` with `skills`