---
title: Get started with Agent Skills in the API
url: https://platform.claude.com/docs/en/agents-and-tools/agent-skills/quickstart
description: Learn how to use Agent Skills to create documents with the Claude API in under 10 minutes.
---

This tutorial shows you how to use Agent Skills to create a PowerPoint presentation. You’ll learn how to enable Skills, make a request, and access the generated file.

## Before you begin

You need a [client SDK](https://platform.claude.com/docs/en/cli-sdks-libraries/overview) for your language, or `curl` and `jq`, and basic familiarity with making API requests.

<Steps continues>
  <Step title="Create a Claude Console account">
    [Sign up](https://platform.claude.com/) for a Claude Console account, or sign in to the one you have.
  </Step>

  <Step title="Choose how to authenticate">
    Signing in with the CLI is recommended for local development.

    For code that runs in CI or on a server with an identity provider, set up [Workload Identity Federation](https://platform.claude.com/docs/en/manage-claude/workload-identity-federation) instead. For other ways to authenticate, see [Authentication](https://platform.claude.com/docs/en/manage-claude/authentication).

    Follow the steps for one of the following options.
  </Step>
</Steps>

**CLI**

<Steps continued>
  <Step title="Install the CLI" stepNumber={3}>
    <Tabs noDeepLinks>
      <Tab title="curl (macOS, Linux, WSL)">
        ```bash
        curl -fsSL https://platform.claude.com/install/ant.sh | sh
        ```
      </Tab>

      <Tab title="Homebrew (macOS)">
        ```bash
        brew install anthropics/tap/ant
        ```
      </Tab>

      <Tab title="go install">
        You can also install the CLI from source with `go install`, which requires Go 1.26.11 or later.

        ```bash
        go install github.com/anthropics/anthropic-cli/v2/cmd/ant@latest
        ```

        `go install` places the binary in `$(go env GOPATH)/bin`. Add that directory to your `PATH` if it isn’t already there:

        ```bash
        export PATH="$PATH:$(go env GOPATH)/bin"
        ```
      </Tab>
    </Tabs>

    On Windows, you can install the CLI inside [Windows Subsystem for Linux (WSL)](https://learn.microsoft.com/windows/wsl/install) with the curl command. If you sign in with the CLI inside WSL, also run your code there so that it finds your sign-in.
  </Step>

  <Step title="Sign in" stepNumber={4}>
    ```bash CLI
    ant auth login
    ```

    Your browser opens. The first time you sign in, select an organization if you belong to more than one, and then a workspace.

    After you sign in, the SDK and the CLI use your credentials automatically unless `ANTHROPIC_API_KEY` is set (see [Which credential is used](https://platform.claude.com/docs/en/manage-claude/authentication#which-credential-is-used)).
  </Step>
</Steps>

**API key**

<Steps continued>
  <Step title="Create an API key" stepNumber={3}>
    Create an API key by following the steps in [Get your Claude API key](https://platform.claude.com/docs/en/get-api-key#create-an-api-key).
  </Step>

  <Step title="Set the environment variable" stepNumber={4}>
    Set the key as an environment variable for your current shell session:

    ```bash
    export ANTHROPIC_API_KEY="sk-ant-..."
    ```

    The SDK and the CLI read `ANTHROPIC_API_KEY` automatically. To set it for every new shell or on Windows, see [API key](https://platform.claude.com/docs/en/cli-sdks-libraries/cli/authentication#api-key) on the CLI authentication options page.
  </Step>
</Steps>

**API key**

To run the CLI examples, install the CLI:

<Tabs noDeepLinks>
  <Tab title="curl (macOS, Linux, WSL)">
    ```bash
    curl -fsSL https://platform.claude.com/install/ant.sh | sh
    ```
  </Tab>

  <Tab title="Homebrew (macOS)">
    ```bash
    brew install anthropics/tap/ant
    ```
  </Tab>

  <Tab title="go install">
    You can also install the CLI from source with `go install`, which requires Go 1.26.11 or later.

    ```bash
    go install github.com/anthropics/anthropic-cli/v2/cmd/ant@latest
    ```

    `go install` places the binary in `$(go env GOPATH)/bin`. Add that directory to your `PATH` if it isn’t already there:

    ```bash
    export PATH="$PATH:$(go env GOPATH)/bin"
    ```
  </Tab>
</Tabs>

On Windows, you can install the CLI inside [Windows Subsystem for Linux (WSL)](https://learn.microsoft.com/windows/wsl/install) with the curl command. If you sign in with the CLI inside WSL, also run your code there so that it finds your sign-in.

## Agent Skills overview

Pre-built Agent Skills extend Claude’s capabilities with specialized expertise for tasks such as creating documents, analyzing data, and processing files. Anthropic provides the following pre-built Agent Skills in the API:

* **PowerPoint (pptx):** Create and edit presentations
* **Excel (xlsx):** Create and analyze spreadsheets
* **Word (docx):** Create and edit documents
* **PDF (pdf):** Generate PDF documents

<Note>
  To create custom Skills, see the [Agent Skills Cookbook](https://platform.claude.com/cookbook/skills-notebooks-01-skills-introduction) for examples of building your own Skills with domain-specific expertise.
</Note>

## Step 1: List available Skills

First, check what Skills are available. Use the Skills API to list all Anthropic-managed Skills. The example is an excerpt from one continuous script, with any imports and client setup at the top:

<CodeGroup>
  **CLI sign-in**

  ```bash cURL
  # List Anthropic-managed Skills
  curl --fail-with-body -sS "https://api.anthropic.com/v1/skills?source=anthropic" \
    -H "Authorization: Bearer $(ant auth print-credentials --access-token)" \
    -H "anthropic-version: 2026-10-21"
  ```

  **API key**

  ```bash cURL
  # List Anthropic-managed Skills
  curl --fail-with-body -sS "https://api.anthropic.com/v1/skills?source=anthropic" \
    -H "x-api-key: $ANTHROPIC_API_KEY" \
    -H "anthropic-version: 2026-10-21"
  ```

  ```bash CLI
  # List Anthropic-managed Skills
  ant skills list --source anthropic
  ```

  ```python Python
  # List Anthropic-managed Skills
  skills = client.skills.list(source="anthropic")

  for skill in skills.data:
      print(f"{skill.id}: {skill.display_name}")
  ```

  ```typescript TypeScript
  // List Anthropic-managed Skills
  const skills = await client.skills.list({ source: "anthropic" });

  for (const skill of skills.data) {
    console.log(`${skill.id}: ${skill.display_name}`);
  }
  ```

  ```csharp C#
  // List Anthropic-managed Skills
  var skills = await client.Skills.List(new SkillListParams { Source = "anthropic" });

  foreach (var skill in skills.Items)
  {
      Console.WriteLine($"{skill.ID}: {skill.DisplayName}");
  }
  ```

  ```go Go
  // List Anthropic-managed Skills
  skills, err := client.Skills.List(ctx, anthropic.SkillListParams{
  	Source: anthropic.String("anthropic"),
  })
  if err != nil {
  	panic(err)
  }

  for _, skill := range skills.Data {
  	fmt.Printf("%s: %s\n", skill.ID, skill.DisplayName)
  }
  ```

  ```java Java
  // List Anthropic-managed Skills
  SkillListPage skills = client.skills().list(
      SkillListParams.builder()
          .source("anthropic")
          .build()
  );

  for (Skill skill : skills.data()) {
      IO.println(skill.id() + ": " + skill.displayName());
  }
  ```

  ```php PHP
  // List Anthropic-managed Skills
  $skills = $client->skills->list(source: 'anthropic');

  foreach ($skills->getItems() as $skill) {
      echo "{$skill->id}: {$skill->displayName}\n";
  }
  ```

  ```ruby Ruby
  # List Anthropic-managed Skills
  skills = client.skills.list(source: "anthropic")

  skills.data.each do |skill|
    puts "#{skill.id}: #{skill.display_name}"
  end
  ```

  ```rust Rust
  // List Anthropic-managed Skills
  let params = SkillListParams::new().source("anthropic");
  let mut skills = client.skills().list(params).auto_pager();
  while let Some(skill) = skills.try_next().await? {
      println!("{}: {}", skill.id, skill.display_name);
  }
  ```
</CodeGroup>

You see the following Skills: `pptx`, `xlsx`, `docx`, and `pdf`.

This API returns each Skill’s metadata: its name and description. Claude loads this metadata at startup to determine which Skills are available. This is the first level of **progressive disclosure**, where Claude discovers Skills without loading their full instructions yet.

## Step 2: Create a presentation

Use the PowerPoint Skill to create a presentation about renewable energy. Specify Skills using the `container` parameter in the Messages API:

<CodeGroup>
  **CLI sign-in**

  ```bash cURL
  # Create a message with the PowerPoint Skill
  response=$(
    curl --fail-with-body -sS https://api.anthropic.com/v1/messages \
      -H "content-type: application/json" \
      -H "Authorization: Bearer $(ant auth print-credentials --access-token)" \
      -H "anthropic-version: 2026-10-21" \
      -d '{
        "model": "claude-opus-5-6",
        "max_tokens": 16000,
        "container": {
          "skills": [{"type": "anthropic", "skill_id": "pptx", "version": "latest"}]
        },
        "messages": [
          {"role": "user", "content": "Create a presentation about renewable energy with 5 slides"}
        ],
        "tools": [{"type": "code_execution_20260521", "name": "code_execution"}]
      }'
  )
  ```

  **API key**

  ```bash cURL
  # Create a message with the PowerPoint Skill
  response=$(
    curl --fail-with-body -sS https://api.anthropic.com/v1/messages \
      -H "content-type: application/json" \
      -H "x-api-key: $ANTHROPIC_API_KEY" \
      -H "anthropic-version: 2026-10-21" \
      -d '{
        "model": "claude-opus-5-6",
        "max_tokens": 16000,
        "container": {
          "skills": [{"type": "anthropic", "skill_id": "pptx", "version": "latest"}]
        },
        "messages": [
          {"role": "user", "content": "Create a presentation about renewable energy with 5 slides"}
        ],
        "tools": [{"type": "code_execution_20260521", "name": "code_execution"}]
      }'
  )
  ```

  ```bash CLI
  # Create a message with the PowerPoint Skill
  response=$(ant messages create --format json <<'YAML'
  model: claude-opus-5-6
  max_tokens: 16000
  container:
    skills:
      - type: anthropic
        skill_id: pptx
        version: latest
  messages:
    - role: user
      content: Create a presentation about renewable energy with 5 slides
  tools:
    - type: code_execution_20260521
      name: code_execution
  YAML
  )
  ```

  ```python Python
  # Create a message with the PowerPoint Skill
  response = client.messages.create(
      model="claude-opus-5-6",
      max_tokens=16000,
      container={
          "skills": [{"type": "anthropic", "skill_id": "pptx", "version": "latest"}]
      },
      messages=[
          {
              "role": "user",
              "content": "Create a presentation about renewable energy with 5 slides",
          }
      ],
      tools=[{"type": "code_execution_20260521", "name": "code_execution"}],
  )

  print(f"stop_reason={response.stop_reason}, blocks={len(response.content)}")
  ```

  ```typescript TypeScript
  // Create a message with the PowerPoint Skill
  const response = await client.messages.create({
    model: "claude-opus-5-6",
    max_tokens: 16000,
    container: {
      skills: [{ type: "anthropic", skill_id: "pptx", version: "latest" }]
    },
    messages: [
      {
        role: "user",
        content: "Create a presentation about renewable energy with 5 slides"
      }
    ],
    tools: [{ type: "code_execution_20260521", name: "code_execution" }]
  });

  console.log(`stop_reason=${response.stop_reason}, blocks=${response.content.length}`);
  ```

  ```csharp C#
  // Create a message with the PowerPoint Skill
  var response = await client.Messages.Create(new MessageCreateParams
  {
      Model = Model.ClaudeOpus5_6,
      MaxTokens = 16000,
      Container = new ContainerParams
      {
          Skills =
          [
              new SkillParams
              {
                  Type = SkillParamsType.Anthropic,
                  SkillID = "pptx",
                  Version = "latest",
              },
          ],
      },
      Messages =
      [
          new UserMessageParam
          {
              Content = "Create a presentation about renewable energy with 5 slides",
          },
      ],
      Tools = [new CodeExecutionTool20260521()],
  });

  Console.WriteLine($"stop_reason={response.StopReason?.Raw()}, blocks={response.Content.Count}");
  ```

  ```go Go
  // Create a message with the PowerPoint Skill
  response, err := client.Messages.New(ctx, anthropic.MessageNewParams{
  	Model:     anthropic.ModelClaudeOpus5_6,
  	MaxTokens: 16000,
  	Container: anthropic.MessageCreateParamsContainerUnion{
  		OfContainers: &anthropic.ContainerParams{
  			Skills: []anthropic.SkillParams{
  				{
  					Type:    anthropic.SkillParamsTypeAnthropic,
  					SkillID: "pptx",
  					Version: anthropic.String("latest"),
  				},
  			},
  		},
  	},
  	Messages: []anthropic.MessageParam{
  		anthropic.NewUserMessage(
  			anthropic.NewTextBlock("Create a presentation about renewable energy with 5 slides"),
  		),
  	},
  	Tools: []anthropic.ToolUnionParam{
  		{OfCodeExecutionTool20260521: &anthropic.CodeExecutionTool20260521Param{}},
  	},
  })
  if err != nil {
  	panic(err)
  }

  fmt.Printf("stop_reason=%s, blocks=%d\n", response.StopReason, len(response.Content))
  ```

  ```java Java
  // Create a message with the PowerPoint Skill
  Message response = client.messages().create(
      MessageCreateParams.builder()
          .model(Model.CLAUDE_OPUS_5_6)
          .maxTokens(16000)
          .container(
              ContainerParams.builder()
                  .addSkill(
                      SkillParams.builder()
                          .type(SkillParams.Type.ANTHROPIC)
                          .skillId("pptx")
                          .version("latest")
                          .build()
                  )
                  .build()
          )
          .addUserMessage("Create a presentation about renewable energy with 5 slides")
          .addTool(CodeExecutionTool20260521.builder().build())
          .build()
  );

  IO.println(
      "stop_reason=" + response.stopReason().orElse(null)
          + ", blocks=" + response.content().size()
  );
  ```

  ```php PHP
  // Create a message with the PowerPoint Skill
  $response = $client->messages->create(
      model: 'claude-opus-5-6',
      maxTokens: 16000,
      container: [
          'skills' => [['type' => 'anthropic', 'skillID' => 'pptx', 'version' => 'latest']],
      ],
      messages: [
          [
              'role' => 'user',
              'content' => 'Create a presentation about renewable energy with 5 slides',
          ],
      ],
      tools: [['type' => 'code_execution_20260521', 'name' => 'code_execution']],
  );

  printf("stop_reason=%s, blocks=%d\n", $response->stopReason, count($response->content));
  ```

  ```ruby Ruby
  # Create a message with the PowerPoint Skill
  response = client.messages.create(
    model: "claude-opus-5-6",
    max_tokens: 16_000,
    container: {
      skills: [{type: "anthropic", skill_id: "pptx", version: "latest"}]
    },
    messages: [
      {
        role: "user",
        content: "Create a presentation about renewable energy with 5 slides"
      }
    ],
    tools: [{type: "code_execution_20260521", name: "code_execution"}]
  )

  puts "stop_reason=#{response.stop_reason}, blocks=#{response.content.length}"
  ```

  ```rust Rust
  // Create a message with the PowerPoint Skill
  let container =
      ContainerParams::new().add_skill(SkillParams::anthropic("pptx").version("latest"));
  let question = MessageParam::user("Create a presentation about renewable energy with 5 slides");
  let params = MessageCreateParams::builder()
      .model(Model::ClaudeOpus5_6)
      .max_tokens(16000)
      .messages([question])
      .container(container)
      .add_tool(CodeExecutionTool20260521::new())
      .build();
  let response = client.messages().create(params).await?;

  if let Some(stop_reason) = &response.stop_reason {
      println!(
          "stop_reason={stop_reason}, blocks={}",
          response.content.len()
      );
  }
  ```
</CodeGroup>

The request includes the following parts:

* **`model`:** A [model that supports the code execution tool](https://platform.claude.com/docs/en/agents-and-tools/tool-use/code-execution-tool#availability-feature-support)
* **`container.skills`:** Specifies which Skills Claude can use
* **`type: "anthropic"`:** Indicates this is an Anthropic-managed Skill
* **`skill_id: "pptx"`:** The PowerPoint Skill identifier
* **`version: "latest"`:** The Skill version set to the most recently published
* **`tools`:** Enables code execution (required for Skills)

<Note>
  The examples use the `code_execution_20260521` tool version, and the Step 3 code parses the result types that current tool versions return. Skills also work with other [code execution tool](https://platform.claude.com/docs/en/agents-and-tools/tool-use/code-execution-tool) versions such as `code_execution_20250825`: any current code execution tool version satisfies the Skills requirement. If you use a different version, use the tool `type` listed on the code execution tool page.
</Note>

When you make this request, Claude automatically matches your task to the relevant Skill. Because you asked for a presentation, Claude determines the PowerPoint Skill is relevant and loads its full instructions: the second level of progressive disclosure. Then Claude runs the Skill’s code to create your presentation.

## Step 3: Download the created file

The presentation was created in the code execution container and saved as a file. The Step 2 `response` includes a file reference with a file ID. Extract the file ID and download the file with the Files API. The example saves it to your system temp directory:

<CodeGroup>
  **CLI sign-in**

  ```bash cURL
  # Extract the file ID. The code execution tool runs the Skill code through
  # its Bash sub-tool, and generated files appear as bash_code_execution_output
  # items inside the bash_code_execution_tool_result block.
  file_id=$(jq -r '
    last(
      .content[]
      | select(.type == "bash_code_execution_tool_result")
      | .content
      | select(.type == "bash_code_execution_result")
      | .content[].file_id
    ) // empty
  ' <<<"$response")

  if [[ -n "$file_id" ]]; then
    # Download the file and save it
    curl --fail-with-body -sS "https://api.anthropic.com/v1/files/$file_id/content" \
      -H "Authorization: Bearer $(ant auth print-credentials --access-token)" \
      -H "anthropic-version: 2026-10-21" \
      -o "${TMPDIR:-/tmp}/renewable_energy.pptx"
  fi
  ```

  **API key**

  ```bash cURL
  # Extract the file ID. The code execution tool runs the Skill code through
  # its Bash sub-tool, and generated files appear as bash_code_execution_output
  # items inside the bash_code_execution_tool_result block.
  file_id=$(jq -r '
    last(
      .content[]
      | select(.type == "bash_code_execution_tool_result")
      | .content
      | select(.type == "bash_code_execution_result")
      | .content[].file_id
    ) // empty
  ' <<<"$response")

  if [[ -n "$file_id" ]]; then
    # Download the file and save it
    curl --fail-with-body -sS "https://api.anthropic.com/v1/files/$file_id/content" \
      -H "x-api-key: $ANTHROPIC_API_KEY" \
      -H "anthropic-version: 2026-10-21" \
      -o "${TMPDIR:-/tmp}/renewable_energy.pptx"
  fi
  ```

  ```bash CLI
  # Extract the file ID. The code execution tool runs the Skill code through
  # its Bash sub-tool, and generated files appear as bash_code_execution_output
  # items inside the bash_code_execution_tool_result block.
  file_id=$(jq -r '
    last(
      .content[]
      | select(.type == "bash_code_execution_tool_result")
      | .content
      | select(.type == "bash_code_execution_result")
      | .content[].file_id
    ) // empty
  ' <<<"$response")

  if [[ -n "$file_id" ]]; then
    # Download the file and save it
    ant files download \
      --file-id "$file_id" \
      --output "${TMPDIR:-/tmp}/renewable_energy.pptx"
  fi
  ```

  ```python Python
  # Extract the file ID. The code execution tool runs the Skill's code through
  # its Bash sub-tool, and generated files appear as bash_code_execution_output
  # items inside the bash_code_execution_tool_result block.
  file_id = None
  for block in response.content:
      if block.type == "bash_code_execution_tool_result":
          if block.content.type == "bash_code_execution_result":
              for output in block.content.content:
                  file_id = output.file_id

  if file_id:
      # Download the file and save it
      output_path = Path(tempfile.gettempdir()) / "renewable_energy.pptx"
      file_content = client.files.download(file_id=file_id)
      file_content.write_to_file(output_path)
      print(f"Presentation saved to {output_path}")
  ```

  ```typescript TypeScript
  // Extract the file ID. The code execution tool runs the Skill's code through
  // its Bash sub-tool, and generated files appear as bash_code_execution_output
  // items inside the bash_code_execution_tool_result block.
  let fileId: string | undefined;
  for (const block of response.content) {
    if (
      block.type === "bash_code_execution_tool_result" &&
      block.content.type === "bash_code_execution_result"
    ) {
      for (const output of block.content.content) {
        fileId = output.file_id;
      }
    }
  }

  if (fileId) {
    // Download the file and save it
    const outputPath = path.join(os.tmpdir(), "renewable_energy.pptx");
    const fileContent = await client.files.download(fileId);
    await fs.writeFile(outputPath, Buffer.from(await fileContent.arrayBuffer()));
    console.log(`Presentation saved to ${outputPath}`);
  }
  ```

  ```csharp C#
  // Extract the file ID. The code execution tool runs the Skill's code through
  // its Bash sub-tool, and generated files appear as bash_code_execution_output
  // items inside the bash_code_execution_tool_result block.
  string? fileId = null;
  foreach (var block in response.Content)
  {
      if (block.TryPickBashCodeExecutionToolResult(out var bashResult)
          && bashResult.Content.TryPickBashCodeExecutionResultBlock(out var bashResultBlock))
      {
          foreach (var output in bashResultBlock.Content)
          {
              fileId = output.FileID;
          }
      }
  }

  if (fileId is not null)
  {
      // Download the file and save it
      var outputPath = Path.Combine(Path.GetTempPath(), "renewable_energy.pptx");
      using var download = await client.Files.Download(fileId);
      await using var source = await download.ReadAsStream();
      await using var destination = File.Create(outputPath);
      await source.CopyToAsync(destination);
      Console.WriteLine($"Presentation saved to {outputPath}");
  }
  ```

  ```go Go
  // Extract the file ID. The code execution tool runs the Skill's code through
  // its Bash sub-tool, and generated files appear as bash_code_execution_output
  // items inside the bash_code_execution_tool_result block.
  var fileID string
  for _, block := range response.Content {
  	switch result := block.AsAny().(type) {
  	case anthropic.BashCodeExecutionToolResultBlock:
  		if result.Content.Type == "bash_code_execution_result" {
  			for _, output := range result.Content.Content {
  				fileID = output.FileID
  			}
  		}
  	}
  }

  if fileID != "" {
  	// Download the file and save it
  	outputPath := filepath.Join(os.TempDir(), "renewable_energy.pptx")
  	fileContent, err := client.Files.Download(ctx, fileID, anthropic.FileDownloadParams{})
  	if err != nil {
  		panic(err)
  	}
  	defer fileContent.Body.Close()
  	outFile, err := os.Create(outputPath)
  	if err != nil {
  		panic(err)
  	}
  	defer outFile.Close()
  	if _, err := io.Copy(outFile, fileContent.Body); err != nil {
  		panic(err)
  	}
  	fmt.Printf("Presentation saved to %s\n", outputPath)
  }
  ```

  ```java Java
  // Extract the file ID. The code execution tool runs the Skill's code through
  // its Bash sub-tool, and generated files appear as bash_code_execution_output
  // items inside the bash_code_execution_tool_result block.
  String fileId = null;
  for (ContentBlock block : response.content()) {
      if (block.isBashCodeExecutionToolResult()) {
          var content = block.asBashCodeExecutionToolResult().content();
          if (content.isBashCodeExecutionResultBlock()) {
              for (var output : content.asBashCodeExecutionResultBlock().content()) {
                  fileId = output.fileId();
              }
          }
      }
  }

  if (fileId != null) {
      // Download the file and save it
      Path outputPath = Files.createTempFile("renewable_energy", ".pptx");
      try (HttpResponse fileContent = client.files().download(fileId)) {
          Files.copy(fileContent.body(), outputPath, StandardCopyOption.REPLACE_EXISTING);
      }
      IO.println("Presentation saved to " + outputPath);
  }
  ```

  ```php PHP
  // Extract the file ID. The code execution tool runs the Skill's code through
  // its Bash sub-tool, and generated files appear as bash_code_execution_output
  // items inside the bash_code_execution_tool_result block.
  $fileId = null;
  foreach ($response->content as $block) {
      if ($block->type !== 'bash_code_execution_tool_result') {
          continue;
      }
      $resultBlock = $block->content;
      if ($resultBlock->type !== 'bash_code_execution_result') {
          continue;
      }
      foreach ($resultBlock->content as $output) {
          $fileId = $output->fileID;
      }
  }

  if ($fileId !== null) {
      // Download the file and save it
      $outputPath = sys_get_temp_dir() . '/renewable_energy.pptx';
      $fileContent = $client->files->download($fileId);
      file_put_contents($outputPath, $fileContent);
      echo "Presentation saved to {$outputPath}\n";
  }
  ```

  ```ruby Ruby
  # Extract the file ID. The code execution tool runs the Skill's code through
  # its Bash sub-tool, and generated files appear as bash_code_execution_output
  # items inside the bash_code_execution_tool_result block.
  file_id = nil
  response.content.each do |block|
    next unless block.type == :bash_code_execution_tool_result

    if block.content[:type].to_s == "bash_code_execution_result"
      Array(block.content[:content]).each { |output| file_id = output[:file_id] }
    end
  end

  if file_id
    # Download the file and save it
    output_path = File.join(Dir.tmpdir, "renewable_energy.pptx")
    file_content = client.files.download(file_id)
    File.binwrite(output_path, file_content.read)
    puts "Presentation saved to #{output_path}"
  end
  ```

  ```rust Rust
  // Extract the file ID. The code execution tool runs the Skill's code through
  // its Bash sub-tool, and generated files appear as bash_code_execution_output
  // items inside the bash_code_execution_tool_result block.
  let file_id = response.content.iter().rev().find_map(|block| {
      if let ContentBlock::BashCodeExecutionToolResult(block) = block
          && let BashCodeExecutionToolResultBlockContent::Result(result) = &block.content
      {
          result.content.last().map(|output| &output.file_id)
      } else {
          None
      }
  });

  if let Some(file_id) = file_id {
      // Download the file and save it
      let output_path = std::env::temp_dir().join("renewable_energy.pptx");
      let file_content = client.files().download(file_id).await?;
      file_content.save_to(&output_path).await?;
      println!("Presentation saved to {}", output_path.display());
  }
  ```
</CodeGroup>

<Note>
  For complete details on working with generated files, see [Retrieve generated files](https://platform.claude.com/docs/en/agents-and-tools/tool-use/code-execution-tool#retrieve-generated-files) in the code execution tool documentation.
</Note>

## Try more examples

Try these variations:

### Create a spreadsheet

<CodeGroup>
  **CLI sign-in**

  ```bash cURL
  curl --fail-with-body -sS https://api.anthropic.com/v1/messages \
    -H "content-type: application/json" \
    -H "Authorization: Bearer $(ant auth print-credentials --access-token)" \
    -H "anthropic-version: 2026-10-21" \
    -d '{
      "model": "claude-opus-5-6",
      "max_tokens": 16000,
      "container": {
        "skills": [{"type": "anthropic", "skill_id": "xlsx", "version": "latest"}]
      },
      "messages": [
        {"role": "user", "content": "Create a quarterly sales tracking spreadsheet with sample data"}
      ],
      "tools": [{"type": "code_execution_20260521", "name": "code_execution"}]
    }'
  ```

  **API key**

  ```bash cURL
  curl --fail-with-body -sS https://api.anthropic.com/v1/messages \
    -H "content-type: application/json" \
    -H "x-api-key: $ANTHROPIC_API_KEY" \
    -H "anthropic-version: 2026-10-21" \
    -d '{
      "model": "claude-opus-5-6",
      "max_tokens": 16000,
      "container": {
        "skills": [{"type": "anthropic", "skill_id": "xlsx", "version": "latest"}]
      },
      "messages": [
        {"role": "user", "content": "Create a quarterly sales tracking spreadsheet with sample data"}
      ],
      "tools": [{"type": "code_execution_20260521", "name": "code_execution"}]
    }'
  ```

  ```bash CLI
  ant messages create <<'YAML'
  model: claude-opus-5-6
  max_tokens: 16000
  container:
    skills:
      - type: anthropic
        skill_id: xlsx
        version: latest
  messages:
    - role: user
      content: Create a quarterly sales tracking spreadsheet with sample data
  tools:
    - type: code_execution_20260521
      name: code_execution
  YAML
  ```

  ```python Python
  response = client.messages.create(
      model="claude-opus-5-6",
      max_tokens=16000,
      container={
          "skills": [{"type": "anthropic", "skill_id": "xlsx", "version": "latest"}]
      },
      messages=[
          {
              "role": "user",
              "content": "Create a quarterly sales tracking spreadsheet with sample data",
          }
      ],
      tools=[{"type": "code_execution_20260521", "name": "code_execution"}],
  )
  ```

  ```typescript TypeScript
  const response = await client.messages.create({
    model: "claude-opus-5-6",
    max_tokens: 16000,
    container: {
      skills: [{ type: "anthropic", skill_id: "xlsx", version: "latest" }]
    },
    messages: [
      {
        role: "user",
        content: "Create a quarterly sales tracking spreadsheet with sample data"
      }
    ],
    tools: [{ type: "code_execution_20260521", name: "code_execution" }]
  });
  ```

  ```csharp C#
  var response = await client.Messages.Create(
      new MessageCreateParams
      {
          Model = Model.ClaudeOpus5_6,
          MaxTokens = 16000,
          Container = new ContainerParams
          {
              Skills =
              [
                  new SkillParams
                  {
                      Type = SkillParamsType.Anthropic,
                      SkillID = "xlsx",
                      Version = "latest",
                  },
              ],
          },
          Messages =
          [
              new UserMessageParam
              {
                  Content = "Create a quarterly sales tracking spreadsheet with sample data",
              },
          ],
          Tools = [new CodeExecutionTool20260521()],
      }
  );
  ```

  ```go Go
  response, err := client.Messages.New(context.Background(), anthropic.MessageNewParams{
  	Model:     anthropic.ModelClaudeOpus5_6,
  	MaxTokens: 16000,
  	Container: anthropic.MessageCreateParamsContainerUnion{
  		OfContainers: &anthropic.ContainerParams{
  			Skills: []anthropic.SkillParams{
  				{
  					Type:    anthropic.SkillParamsTypeAnthropic,
  					SkillID: "xlsx",
  					Version: anthropic.String("latest"),
  				},
  			},
  		},
  	},
  	Messages: []anthropic.MessageParam{
  		anthropic.NewUserMessage(anthropic.NewTextBlock("Create a quarterly sales tracking spreadsheet with sample data")),
  	},
  	Tools: []anthropic.ToolUnionParam{
  		{
  			OfCodeExecutionTool20260521: &anthropic.CodeExecutionTool20260521Param{},
  		},
  	},
  })
  if err != nil {
  	panic(err)
  }
  ```

  ```java Java
  Message response = client.messages().create(
      MessageCreateParams.builder()
          .model(CLAUDE_OPUS_5_6)
          .maxTokens(16000)
          .container(
              ContainerParams.builder()
                  .addSkill(
                      SkillParams.builder()
                          .type(ANTHROPIC)
                          .skillId("xlsx")
                          .version("latest")
                          .build()
                  )
                  .build()
          )
          .addUserMessage("Create a quarterly sales tracking spreadsheet with sample data")
          .addTool(CodeExecutionTool20260521.builder().build())
          .build()
  );

  ```

  ```php PHP
  $response = $client->messages->create(
      model: 'claude-opus-5-6',
      maxTokens: 16000,
      container: [
          'skills' => [
              ['type' => 'anthropic', 'skillID' => 'xlsx', 'version' => 'latest'],
          ],
      ],
      messages: [
          [
              'role' => 'user',
              'content' => 'Create a quarterly sales tracking spreadsheet with sample data',
          ],
      ],
      tools: [['type' => 'code_execution_20260521', 'name' => 'code_execution']],
  );
  ```

  ```ruby Ruby
  response = client.messages.create(
    model: "claude-opus-5-6",
    max_tokens: 16_000,
    container: {
      skills: [{type: "anthropic", skill_id: "xlsx", version: "latest"}]
    },
    messages: [
      {
        role: "user",
        content: "Create a quarterly sales tracking spreadsheet with sample data"
      }
    ],
    tools: [{type: "code_execution_20260521", name: "code_execution"}]
  )
  ```

  ```rust Rust
  let container =
      ContainerParams::new().add_skill(SkillParams::anthropic("xlsx").version("latest"));
  let question =
      MessageParam::user("Create a quarterly sales tracking spreadsheet with sample data");
  let params = MessageCreateParams::builder()
      .model(Model::ClaudeOpus5_6)
      .max_tokens(16000)
      .messages([question])
      .container(container)
      .add_tool(CodeExecutionTool20260521::new())
      .build();
  let response = client.messages().create(params).await?;
  ```
</CodeGroup>

### Create a Word document

<CodeGroup>
  **CLI sign-in**

  ```bash cURL
  curl --fail-with-body -sS https://api.anthropic.com/v1/messages \
    -H "content-type: application/json" \
    -H "Authorization: Bearer $(ant auth print-credentials --access-token)" \
    -H "anthropic-version: 2026-10-21" \
    -d '{
      "model": "claude-opus-5-6",
      "max_tokens": 16000,
      "container": {
        "skills": [{"type": "anthropic", "skill_id": "docx", "version": "latest"}]
      },
      "messages": [
        {"role": "user", "content": "Write a 2-page report on the benefits of renewable energy"}
      ],
      "tools": [{"type": "code_execution_20260521", "name": "code_execution"}]
    }'
  ```

  **API key**

  ```bash cURL
  curl --fail-with-body -sS https://api.anthropic.com/v1/messages \
    -H "content-type: application/json" \
    -H "x-api-key: $ANTHROPIC_API_KEY" \
    -H "anthropic-version: 2026-10-21" \
    -d '{
      "model": "claude-opus-5-6",
      "max_tokens": 16000,
      "container": {
        "skills": [{"type": "anthropic", "skill_id": "docx", "version": "latest"}]
      },
      "messages": [
        {"role": "user", "content": "Write a 2-page report on the benefits of renewable energy"}
      ],
      "tools": [{"type": "code_execution_20260521", "name": "code_execution"}]
    }'
  ```

  ```bash CLI
  ant messages create <<'YAML'
  model: claude-opus-5-6
  max_tokens: 16000
  container:
    skills:
      - type: anthropic
        skill_id: docx
        version: latest
  messages:
    - role: user
      content: Write a 2-page report on the benefits of renewable energy
  tools:
    - type: code_execution_20260521
      name: code_execution
  YAML
  ```

  ```python Python
  response = client.messages.create(
      model="claude-opus-5-6",
      max_tokens=16000,
      container={
          "skills": [{"type": "anthropic", "skill_id": "docx", "version": "latest"}]
      },
      messages=[
          {
              "role": "user",
              "content": "Write a 2-page report on the benefits of renewable energy",
          }
      ],
      tools=[{"type": "code_execution_20260521", "name": "code_execution"}],
  )
  ```

  ```typescript TypeScript
  const response = await client.messages.create({
    model: "claude-opus-5-6",
    max_tokens: 16000,
    container: {
      skills: [{ type: "anthropic", skill_id: "docx", version: "latest" }]
    },
    messages: [
      {
        role: "user",
        content: "Write a 2-page report on the benefits of renewable energy"
      }
    ],
    tools: [{ type: "code_execution_20260521", name: "code_execution" }]
  });
  ```

  ```csharp C#
  var response = await client.Messages.Create(
      new MessageCreateParams
      {
          Model = Model.ClaudeOpus5_6,
          MaxTokens = 16000,
          Container = new ContainerParams
          {
              Skills =
              [
                  new SkillParams
                  {
                      Type = SkillParamsType.Anthropic,
                      SkillID = "docx",
                      Version = "latest",
                  },
              ],
          },
          Messages =
          [
              new UserMessageParam
              {
                  Content = "Write a 2-page report on the benefits of renewable energy",
              },
          ],
          Tools = [new CodeExecutionTool20260521()],
      }
  );
  ```

  ```go Go
  response, err := client.Messages.New(context.Background(), anthropic.MessageNewParams{
  	Model:     anthropic.ModelClaudeOpus5_6,
  	MaxTokens: 16000,
  	Container: anthropic.MessageCreateParamsContainerUnion{
  		OfContainers: &anthropic.ContainerParams{
  			Skills: []anthropic.SkillParams{
  				{
  					Type:    anthropic.SkillParamsTypeAnthropic,
  					SkillID: "docx",
  					Version: anthropic.String("latest"),
  				},
  			},
  		},
  	},
  	Messages: []anthropic.MessageParam{
  		anthropic.NewUserMessage(anthropic.NewTextBlock("Write a 2-page report on the benefits of renewable energy")),
  	},
  	Tools: []anthropic.ToolUnionParam{
  		{
  			OfCodeExecutionTool20260521: &anthropic.CodeExecutionTool20260521Param{},
  		},
  	},
  })
  if err != nil {
  	panic(err)
  }
  ```

  ```java Java
  Message response = client.messages().create(
      MessageCreateParams.builder()
          .model(CLAUDE_OPUS_5_6)
          .maxTokens(16000)
          .container(
              ContainerParams.builder()
                  .addSkill(
                      SkillParams.builder()
                          .type(ANTHROPIC)
                          .skillId("docx")
                          .version("latest")
                          .build()
                  )
                  .build()
          )
          .addUserMessage("Write a 2-page report on the benefits of renewable energy")
          .addTool(CodeExecutionTool20260521.builder().build())
          .build()
  );

  ```

  ```php PHP
  $response = $client->messages->create(
      model: 'claude-opus-5-6',
      maxTokens: 16000,
      container: [
          'skills' => [
              ['type' => 'anthropic', 'skillID' => 'docx', 'version' => 'latest'],
          ],
      ],
      messages: [
          [
              'role' => 'user',
              'content' => 'Write a 2-page report on the benefits of renewable energy',
          ],
      ],
      tools: [['type' => 'code_execution_20260521', 'name' => 'code_execution']],
  );
  ```

  ```ruby Ruby
  response = client.messages.create(
    model: "claude-opus-5-6",
    max_tokens: 16_000,
    container: {
      skills: [{type: "anthropic", skill_id: "docx", version: "latest"}]
    },
    messages: [
      {
        role: "user",
        content: "Write a 2-page report on the benefits of renewable energy"
      }
    ],
    tools: [{type: "code_execution_20260521", name: "code_execution"}]
  )
  ```

  ```rust Rust
  let container =
      ContainerParams::new().add_skill(SkillParams::anthropic("docx").version("latest"));
  let question = MessageParam::user("Write a 2-page report on the benefits of renewable energy");
  let params = MessageCreateParams::builder()
      .model(Model::ClaudeOpus5_6)
      .max_tokens(16000)
      .messages([question])
      .container(container)
      .add_tool(CodeExecutionTool20260521::new())
      .build();
  let response = client.messages().create(params).await?;
  ```
</CodeGroup>

### Generate a PDF

<CodeGroup>
  **CLI sign-in**

  ```bash cURL
  curl --fail-with-body -sS https://api.anthropic.com/v1/messages \
    -H "content-type: application/json" \
    -H "Authorization: Bearer $(ant auth print-credentials --access-token)" \
    -H "anthropic-version: 2026-10-21" \
    -d '{
      "model": "claude-opus-5-6",
      "max_tokens": 16000,
      "container": {
        "skills": [{"type": "anthropic", "skill_id": "pdf", "version": "latest"}]
      },
      "messages": [
        {"role": "user", "content": "Generate a PDF invoice template"}
      ],
      "tools": [{"type": "code_execution_20260521", "name": "code_execution"}]
    }'
  ```

  **API key**

  ```bash cURL
  curl --fail-with-body -sS https://api.anthropic.com/v1/messages \
    -H "content-type: application/json" \
    -H "x-api-key: $ANTHROPIC_API_KEY" \
    -H "anthropic-version: 2026-10-21" \
    -d '{
      "model": "claude-opus-5-6",
      "max_tokens": 16000,
      "container": {
        "skills": [{"type": "anthropic", "skill_id": "pdf", "version": "latest"}]
      },
      "messages": [
        {"role": "user", "content": "Generate a PDF invoice template"}
      ],
      "tools": [{"type": "code_execution_20260521", "name": "code_execution"}]
    }'
  ```

  ```bash CLI
  ant messages create <<'YAML'
  model: claude-opus-5-6
  max_tokens: 16000
  container:
    skills:
      - type: anthropic
        skill_id: pdf
        version: latest
  messages:
    - role: user
      content: Generate a PDF invoice template
  tools:
    - type: code_execution_20260521
      name: code_execution
  YAML
  ```

  ```python Python
  response = client.messages.create(
      model="claude-opus-5-6",
      max_tokens=16000,
      container={
          "skills": [{"type": "anthropic", "skill_id": "pdf", "version": "latest"}]
      },
      messages=[
          {
              "role": "user",
              "content": "Generate a PDF invoice template",
          }
      ],
      tools=[{"type": "code_execution_20260521", "name": "code_execution"}],
  )
  ```

  ```typescript TypeScript
  const response = await client.messages.create({
    model: "claude-opus-5-6",
    max_tokens: 16000,
    container: {
      skills: [{ type: "anthropic", skill_id: "pdf", version: "latest" }]
    },
    messages: [
      {
        role: "user",
        content: "Generate a PDF invoice template"
      }
    ],
    tools: [{ type: "code_execution_20260521", name: "code_execution" }]
  });
  ```

  ```csharp C#
  var response = await client.Messages.Create(
      new MessageCreateParams
      {
          Model = Model.ClaudeOpus5_6,
          MaxTokens = 16000,
          Container = new ContainerParams
          {
              Skills =
              [
                  new SkillParams
                  {
                      Type = SkillParamsType.Anthropic,
                      SkillID = "pdf",
                      Version = "latest",
                  },
              ],
          },
          Messages = [new UserMessageParam { Content = "Generate a PDF invoice template" }],
          Tools = [new CodeExecutionTool20260521()],
      }
  );
  ```

  ```go Go
  response, err := client.Messages.New(context.Background(), anthropic.MessageNewParams{
  	Model:     anthropic.ModelClaudeOpus5_6,
  	MaxTokens: 16000,
  	Container: anthropic.MessageCreateParamsContainerUnion{
  		OfContainers: &anthropic.ContainerParams{
  			Skills: []anthropic.SkillParams{
  				{
  					Type:    anthropic.SkillParamsTypeAnthropic,
  					SkillID: "pdf",
  					Version: anthropic.String("latest"),
  				},
  			},
  		},
  	},
  	Messages: []anthropic.MessageParam{
  		anthropic.NewUserMessage(anthropic.NewTextBlock("Generate a PDF invoice template")),
  	},
  	Tools: []anthropic.ToolUnionParam{
  		{
  			OfCodeExecutionTool20260521: &anthropic.CodeExecutionTool20260521Param{},
  		},
  	},
  })
  if err != nil {
  	panic(err)
  }
  ```

  ```java Java
  Message response = client.messages().create(
      MessageCreateParams.builder()
          .model(CLAUDE_OPUS_5_6)
          .maxTokens(16000)
          .container(
              ContainerParams.builder()
                  .addSkill(
                      SkillParams.builder()
                          .type(ANTHROPIC)
                          .skillId("pdf")
                          .version("latest")
                          .build()
                  )
                  .build()
          )
          .addUserMessage("Generate a PDF invoice template")
          .addTool(CodeExecutionTool20260521.builder().build())
          .build()
  );

  ```

  ```php PHP
  $response = $client->messages->create(
      model: 'claude-opus-5-6',
      maxTokens: 16000,
      container: [
          'skills' => [
              ['type' => 'anthropic', 'skillID' => 'pdf', 'version' => 'latest'],
          ],
      ],
      messages: [
          [
              'role' => 'user',
              'content' => 'Generate a PDF invoice template',
          ],
      ],
      tools: [['type' => 'code_execution_20260521', 'name' => 'code_execution']],
  );
  ```

  ```ruby Ruby
  response = client.messages.create(
    model: "claude-opus-5-6",
    max_tokens: 16_000,
    container: {
      skills: [{type: "anthropic", skill_id: "pdf", version: "latest"}]
    },
    messages: [
      {
        role: "user",
        content: "Generate a PDF invoice template"
      }
    ],
    tools: [{type: "code_execution_20260521", name: "code_execution"}]
  )
  ```

  ```rust Rust
  let container =
      ContainerParams::new().add_skill(SkillParams::anthropic("pdf").version("latest"));
  let question = MessageParam::user("Generate a PDF invoice template");
  let params = MessageCreateParams::builder()
      .model(Model::ClaudeOpus5_6)
      .max_tokens(16000)
      .messages([question])
      .container(container)
      .add_tool(CodeExecutionTool20260521::new())
      .build();
  let response = client.messages().create(params).await?;
  ```
</CodeGroup>

## Next steps

<CardGroup cols={2}>
  <Card title="Skill authoring best practices" icon="edit" href="https://platform.claude.com/docs/en/agents-and-tools/agent-skills/best-practices">
    Learn how to write effective Skills that Claude can discover and use successfully.
  </Card>

  <Card title="Using Agent Skills with the API" icon="book" href="https://platform.claude.com/docs/en/build-with-claude/skills-guide">
    Learn how to use Agent Skills to extend Claude’s capabilities through the API.
  </Card>

  <Card title="Create custom Skills" icon="code" href="https://platform.claude.com/docs/en/api/skills/create">
    Upload your own Skills for specialized tasks.
  </Card>

  <Card title="Use Skills in Claude Code" icon="terminal" href="https://code.claude.com/docs/en/skills">
    Learn about Skills in Claude Code.
  </Card>

  <Card title="Agent Skills Cookbook" icon="book" href="https://platform.claude.com/cookbook/skills-notebooks-01-skills-introduction">
    Explore example Skills and implementation patterns.
  </Card>
</CardGroup>