---
title: Skill authoring best practices
url: https://platform.claude.com/docs/en/agents-and-tools/agent-skills/best-practices
description: Learn how to write effective Skills that Claude can discover and use successfully.
---

Good Skills are concise, well-structured, and tested with real usage. This guide provides practical authoring decisions to help you write Skills that Claude can discover and use effectively.

For conceptual background on how Skills work, see [Agent Skills](https://platform.claude.com/docs/en/agents-and-tools/agent-skills/overview).

## Core principles

### Concise is key

The [context window](https://platform.claude.com/docs/en/build-with-claude/context-windows) is a public good. Your Skill shares the context window with everything else Claude needs, including:

* The system prompt
* Conversation history
* Other Skills’ metadata
* Your actual request

Not every token in your Skill has an immediate cost. At startup, only the metadata (name and description) from all Skills is pre-loaded. Claude reads `SKILL.md` only when the Skill becomes relevant, and reads additional files only as needed. However, being concise in `SKILL.md` still matters: once Claude loads it, every token competes with conversation history and other context.

**Default assumption:** Claude is already very smart

Only add context Claude doesn’t already have. Challenge each piece of information:

* “Does Claude really need this explanation?”
* “Can I assume Claude has this information?”
* “Does this paragraph justify its token cost?”

**Good example: Concise** (approximately 50 tokens):

````markdown
## Extract PDF text

Use pdfplumber for text extraction:

```python
import pdfplumber

with pdfplumber.open("file.pdf") as pdf:
    text = pdf.pages[0].extract_text()
```
````

**Bad example: Too verbose** (approximately 150 tokens):

```markdown
## Extract PDF text

PDF (Portable Document Format) files are a common file format that contains
text, images, and other content. To extract text from a PDF, you'll need to
use a library. There are many libraries available for PDF processing, but
pdfplumber is recommended because it's easy to use and handles most cases well.
First, you'll need to install it using pip. Then you can use the code below...
```

The concise version assumes Claude already has information about PDFs and how libraries work.

### Set appropriate degrees of freedom

Match the level of specificity to the task’s fragility and variability.

**High freedom** (text-based instructions):

Use when:

* Multiple approaches are valid
* Decisions depend on context
* Heuristics guide the approach

Example:

```markdown
## Code review process

1. Analyze the code structure and organization
2. Check for potential bugs or edge cases
3. Suggest improvements for readability and maintainability
4. Verify adherence to project conventions
```

**Medium freedom** (pseudocode or scripts with parameters):

Use when:

* A preferred pattern exists
* Some variation is acceptable
* Configuration affects behavior

Example:

````markdown
## Generate report

Use this template and customize as needed:

```python
def generate_report(data, format="markdown", include_charts=True):
    # Process data
    # Generate output in specified format
    # Optionally include visualizations
```
````

**Low freedom** (specific scripts, few or no parameters):

Use when:

* Operations are fragile and error-prone
* Consistency is critical
* A specific sequence must be followed

Example:

````markdown
## Database migration

Run exactly this script:

```bash
python scripts/migrate.py --verify --backup
```

Do not modify the command or add additional flags.
````

**Analogy:** Think of Claude as a robot exploring a path:

* **Narrow bridge with cliffs on both sides:** There’s only one safe way forward. Provide specific guardrails and exact instructions (low freedom). Example: database migrations that must run in exact sequence.
* **Open field with no hazards:** Many paths lead to success. Give general direction and trust Claude to find the best route (high freedom). Example: code reviews where context determines the best approach.

### Test with all models you plan to use

Skills act as additions to models, so effectiveness depends on the underlying model. Test your Skill with all the models you plan to use it with.

**Testing considerations by model:**

* **Claude Haiku** (fast, economical): Does the Skill provide enough guidance?
* **Claude Sonnet** (balanced): Is the Skill clear and efficient?
* **Claude Opus** (powerful reasoning): Does the Skill avoid over-explaining?

What works perfectly for Opus might need more detail for Haiku. If you plan to use your Skill across multiple models, aim for instructions that work well with all of them.

## Skill structure

<Note>
  **YAML Frontmatter:** The SKILL.md frontmatter requires two fields:

  `name`:

  * Maximum 64 characters
  * Must contain only lowercase letters, numbers, and hyphens
  * Cannot contain XML tags
  * Cannot contain reserved words: `anthropic`, `claude`

  `description`:

  * Must be non-empty
  * Maximum 1,024 characters
  * Cannot contain XML tags
  * Should describe what the Skill does and when to use it

  For complete Skill structure details, see [Skill structure](https://platform.claude.com/docs/en/agents-and-tools/agent-skills/overview#skill-structure) in Agent Skills.
</Note>

### Naming conventions

Use consistent naming patterns to make Skills easier to reference and discuss. Consider using **gerund form** (verb + -ing) for Skill names, as this clearly describes the activity or capability the Skill provides.

Remember that the `name` field must use lowercase letters, numbers, and hyphens only.

**Good naming examples (gerund form):**

* `processing-pdfs`
* `analyzing-spreadsheets`
* `managing-databases`
* `testing-code`
* `writing-documentation`

**Acceptable alternatives:**

* Noun phrases: `pdf-processing`, `spreadsheet-analysis`
* Action-oriented: `process-pdfs`, `analyze-spreadsheets`

**Avoid:**

* Vague names: `helper`, `utils`, `tools`
* Overly generic: `documents`, `data`, `files`
* Reserved words: `anthropic-helper`, `claude-tools`
* Inconsistent patterns within your skill collection

Consistent naming makes it easier to:

* Reference Skills in documentation and conversations
* Understand what a Skill does from its name
* Organize and search through multiple Skills
* Maintain a professional, cohesive skill library

### Writing effective descriptions

The `description` field makes Skill discovery possible and should include both what the Skill does and when to use it.

<Warning>
  **Always write in third person**. The description is injected into the system prompt, and inconsistent point-of-view can cause discovery problems.

  * **Good:** “Processes Excel files and generates reports”
  * **Avoid:** “I can help you process Excel files”
  * **Avoid:** “You can use this to process Excel files”
</Warning>

**Be specific and include key terms**. Include both what the Skill does and specific triggers/contexts for when to use it.

Each Skill has exactly one description field. The description is critical for skill selection: Claude uses it to choose the right Skill from potentially 100+ available Skills. Your description must provide enough detail for Claude to determine when to select this Skill, whereas the rest of `SKILL.md` provides the implementation details.

Effective examples:

**PDF Processing skill:**

```yaml
description: Extract text and tables from PDF files, fill forms, merge documents. Use when working with PDF files or when the user mentions PDFs, forms, or document extraction.
```

**Excel Analysis skill:**

```yaml
description: Analyze Excel spreadsheets, create pivot tables, generate charts. Use when analyzing Excel files, spreadsheets, tabular data, or .xlsx files.
```

**Git Commit Helper skill:**

```yaml
description: Generate descriptive commit messages by analyzing git diffs. Use when the user asks for help writing commit messages or reviewing staged changes.
```

Avoid vague descriptions such as these:

```yaml
description: Helps with documents
```

```yaml
description: Processes data
```

```yaml
description: Does stuff with files
```

### Progressive disclosure patterns

`SKILL.md` serves as an overview that points Claude to detailed materials as needed, like a table of contents in an onboarding guide. For an explanation of how progressive disclosure works, see [How Skills work](https://platform.claude.com/docs/en/agents-and-tools/agent-skills/overview#how-skills-work) in the overview.

**Practical guidance:**

* Keep the `SKILL.md` body under 500 lines for optimal performance.
* Split content into separate files when approaching this limit.
* Use the following patterns to organize instructions, code, and resources effectively.

#### Visual overview: From simple to complex

A basic Skill starts with just a `SKILL.md` file containing metadata and instructions:

<Frame>
  ![Simple SKILL.md file showing YAML frontmatter and markdown body](https://platform.claude.com/docs/images/agent-skills-simple-file.svg)

  * A simple SKILL.md file
  * File
    * pdf/SKILL.md
    * Parts of the file, from top to bottom
      * YAML Frontmatter
        * \---
        * name: PDF Processing
        * description: Comprehensive PDF toolkit for extracting text and tables, merging/splitting documents, and filling-out forms.
        * \---
      * Markdown
        * \## Overview
        * This guide covers essential PDF processing operations using Python libraries and command-line tools. For advanced features, JavaScript
        * libraries, and detailed examples, see ./reference.md. If you need to fill out a PDF form, read ./forms.md and follow its instructions.
        * \## Quick Start
        * \`\`\`python
        * from pypdf import PdfReader, PdfWriter
        * \# Read a PDF
        * reader = PdfReader("document.pdf")
        * print(f"Pages: \{len(reader.pages)}")
        * \# Extract text
        * text = ""
        * for page in reader.pages:
        * text += page.extract\_text()
        * \`\`\`
</Frame>

As your Skill grows, you can bundle additional content that Claude loads only when needed:

<Frame>
  ![Bundling additional reference files such as reference.md and forms.md.](https://platform.claude.com/docs/images/agent-skills-bundling-content.svg)

  * Bundling additional content
  * Files
    * pdf/SKILL.md
      * Parts of the file, from top to bottom
        * YAML Frontmatter
          * \---
          * name: PDF Processing
          * description: Comprehensive PDF toolkit for extracting text and
          * tables, merging/splitting documents, and filling-out forms.
          * \---
        * Markdown
          * \## Overview
          * This guide covers essential PDF processing operations using Python
          * libraries and command-line tools. For advanced features,
          * JavaScript libraries, and detailed examples, see ./reference.md.
          * If you need to fill out a PDF form, read ./forms.md and follow its
          * instructions.
          * \## Quick Start
          * \`\`\`python
          * from pypdf import PdfReader, PdfWriter
          * \# Read a PDF
          * reader = PdfReader("document.pdf")
          * print(f"Pages: \{len(reader.pages)}")
          * \# Extract text
          * text = ""
          * for page in reader.pages:
          * text += page.extract\_text()
          * \`\`\`
          * The highlighted path ./reference.md refers to the file pdf/reference.md
          * The highlighted path ./forms.md refers to the file pdf/forms.md
    * pdf/reference.md
      * Contents of the file
        * \# PDF Processing Advanced Reference
        * This document contains advanced PDF processing features,
        * detailed examples, and additional libraries not covered
        * in the main skill instructions.
        * \## pypdfium2 Library (Apache/BSD License)
        * \### Overview
        * pypdfium2 is a Python binding for PDFium (Chromium's PDF
        * library). It's excellent for fast PDF rendering, image
        * generation, and serves as ...
    * pdf/forms.md
      * Contents of the file
        * If you need to fill out a PDF form, first check to see
        * if the PDF has fillable form fields. Run this script
        * from this file's directory:
        * \`python scripts/check\_fillable\_fields \<file.pdf>\`,
        * and depending on the result go to either the "Fillable
        * fields" or "Non-fillable fields" and follow those
        * instructions.
        * \# Fillable fields
        * If the PDF has fillable form fields:
        * \- Run this script from this file's directory:
        * \`python scripts/extract\_form\_field\_info.py \<input.pdf>
        * \<fields.json>\`.
        * ...
</Frame>

The complete Skill directory structure might look like this:

* `pdf/`

  * `SKILL.md`: Main instructions (loaded when triggered)

  * `FORMS.md`: Form-filling guide (loaded as needed)

  * `reference.md`: API reference (loaded as needed)

  * `examples.md`: Usage examples (loaded as needed)

  * `scripts/`

    * `analyze_form.py`: Utility script (run, not loaded)
    * `fill_form.py`: Form filling script
    * `validate.py`: Validation script

#### Pattern 1: High-level guide with references

````markdown
---
name: pdf-processing
description: Extracts text and tables from PDF files, fills forms, and merges documents. Use when working with PDF files or when the user mentions PDFs, forms, or document extraction.
---

# PDF Processing

## Quick start

Extract text with pdfplumber:
```python
import pdfplumber
with pdfplumber.open("file.pdf") as pdf:
    text = pdf.pages[0].extract_text()
```

## Advanced features

**Form filling**: See [FORMS.md](FORMS.md) for complete guide
**API reference**: See [REFERENCE.md](REFERENCE.md) for all methods
**Examples**: See [EXAMPLES.md](EXAMPLES.md) for common patterns
````

Claude loads `FORMS.md`, `REFERENCE.md`, or `EXAMPLES.md` only when needed.

#### Pattern 2: Domain-specific organization

For Skills with multiple domains, organize content by domain to avoid loading irrelevant context. When a user asks about sales metrics, Claude only needs to read sales-related schemas, not finance or marketing data. This keeps token usage low and context focused.

* `bigquery-skill/`

  * `SKILL.md` (overview and navigation)

  * `reference/`

    * `finance.md` (revenue, billing metrics)
    * `sales.md` (opportunities, pipeline)
    * `product.md` (API usage, features)
    * `marketing.md` (campaigns, attribution)

````markdown SKILL.md
# BigQuery Data Analysis

## Available datasets

**Finance**: Revenue, ARR, billing → See [reference/finance.md](reference/finance.md)
**Sales**: Opportunities, pipeline, accounts → See [reference/sales.md](reference/sales.md)
**Product**: API usage, features, adoption → See [reference/product.md](reference/product.md)
**Marketing**: Campaigns, attribution, email → See [reference/marketing.md](reference/marketing.md)

## Quick search

Find specific metrics using grep:

```bash
grep -i "revenue" reference/finance.md
grep -i "pipeline" reference/sales.md
grep -i "api usage" reference/product.md
```
````

#### Pattern 3: Conditional details

Show basic content and link to advanced content:

```markdown
# DOCX Processing

## Creating documents

Use docx-js for new documents. See [DOCX-JS.md](DOCX-JS.md).

## Editing documents

For simple edits, modify the XML directly.

**For tracked changes**: See [REDLINING.md](REDLINING.md)
**For OOXML details**: See [OOXML.md](OOXML.md)
```

Claude reads `REDLINING.md` or `OOXML.md` only when the user needs those features.

### Avoid deeply nested references

Claude might partially read files when they’re referenced from other referenced files. When encountering nested references, Claude might use commands such as `head -100` to preview content rather than reading entire files, resulting in incomplete information.

**Keep references one level deep from `SKILL.md`**. All reference files should link directly from `SKILL.md` to ensure Claude reads complete files when needed.

**Bad example: Too deep:**

```markdown
# SKILL.md
See [advanced.md](advanced.md)...

# advanced.md
See [details.md](details.md)...

# details.md
Here's the actual information...
```

**Good example: One level deep:**

```markdown
# SKILL.md

**Basic usage**: [instructions in SKILL.md]
**Advanced features**: See [advanced.md](advanced.md)
**API reference**: See [reference.md](reference.md)
**Examples**: See [examples.md](examples.md)
```

### Structure longer reference files with a table of contents

For reference files longer than 100 lines, include a table of contents at the top. This ensures Claude can see the full scope of available information even when previewing with partial reads.

**Example:**

```markdown
# API Reference

## Contents
- Authentication and setup
- Core methods (create, read, update, delete)
- Advanced features (batch operations, webhooks)
- Error handling patterns
- Code examples

## Authentication and setup
...

## Core methods
...
```

Claude can then read the complete file or jump to specific sections as needed.

For details on how this filesystem-based architecture makes progressive disclosure possible, see the [Runtime environment](https://platform.claude.com/docs/en/agents-and-tools/agent-skills/best-practices#runtime-environment) section later in this guide.

## Workflows and feedback loops

### Use workflows for complex tasks

Break complex operations into clear, sequential steps. For particularly complex workflows, provide a checklist that Claude can copy into its response and check off as it progresses.

**Example 1: Research synthesis workflow** (for Skills without code):

````markdown
## Research synthesis workflow

Copy this checklist and track your progress:

```
Research Progress:
- [ ] Step 1: Read all source documents
- [ ] Step 2: Identify key themes
- [ ] Step 3: Cross-reference claims
- [ ] Step 4: Create structured summary
- [ ] Step 5: Verify citations
```

**Step 1: Read all source documents**

Review each document in the `sources/` directory. Note the main arguments and supporting evidence.

**Step 2: Identify key themes**

Look for patterns across sources. What themes appear repeatedly? Where do sources agree or disagree?

**Step 3: Cross-reference claims**

For each major claim, verify it appears in the source material. Note which source supports each point.

**Step 4: Create structured summary**

Organize findings by theme. Include:
- Main claim
- Supporting evidence from sources
- Conflicting viewpoints (if any)

**Step 5: Verify citations**

Check that every claim references the correct source document. If citations are incomplete, return to Step 3.
````

This example shows how workflows apply to analysis tasks that don’t require code. The checklist pattern works for any complex, multistep process.

**Example 2: PDF form filling workflow** (for Skills with code):

````markdown
## PDF form filling workflow

Copy this checklist and check off items as you complete them:

```
Task Progress:
- [ ] Step 1: Analyze the form (run analyze_form.py)
- [ ] Step 2: Create field mapping (edit fields.json)
- [ ] Step 3: Validate mapping (run validate_fields.py)
- [ ] Step 4: Fill the form (run fill_form.py)
- [ ] Step 5: Verify output (run verify_output.py)
```

**Step 1: Analyze the form**

Run: `python scripts/analyze_form.py input.pdf`

This extracts form fields and their locations, saving to `fields.json`.

**Step 2: Create field mapping**

Edit `fields.json` to add values for each field.

**Step 3: Validate mapping**

Run: `python scripts/validate_fields.py fields.json`

Fix any validation errors before continuing.

**Step 4: Fill the form**

Run: `python scripts/fill_form.py input.pdf fields.json output.pdf`

**Step 5: Verify output**

Run: `python scripts/verify_output.py output.pdf`

If verification fails, return to Step 2.
````

Clear steps prevent Claude from skipping critical validation. The checklist helps both Claude and you track progress through multistep workflows.

### Implement feedback loops

**Common pattern:** Run validator → fix errors → repeat

This pattern greatly improves output quality.

**Example 1: Style guide compliance** (for Skills without code):

```markdown
## Content review process

1. Draft your content following the guidelines in STYLE_GUIDE.md
2. Review against the checklist:
   - Check terminology consistency
   - Verify examples follow the standard format
   - Confirm all required sections are present
3. If issues found:
   - Note each issue with specific section reference
   - Revise the content
   - Review the checklist again
4. Only proceed when all requirements are met
5. Finalize and save the document
```

This shows the validation loop pattern using reference documents instead of scripts. The “validator” is `STYLE_GUIDE.md`, and Claude performs the check by reading and comparing.

**Example 2: Document editing process** (for Skills with code):

```markdown
## Document editing process

1. Make your edits to `word/document.xml`
2. **Validate immediately**: `python ooxml/scripts/validate.py unpacked_dir/`
3. If validation fails:
   - Review the error message carefully
   - Fix the issues in the XML
   - Run validation again
4. **Only proceed when validation passes**
5. Rebuild: `python ooxml/scripts/pack.py unpacked_dir/ output.docx`
6. Test the output document
```

The validation loop catches errors early.

## Content guidelines

### Avoid time-sensitive information

Don’t include information that will become outdated:

**Bad example: Time-sensitive** (will become wrong):

```markdown
If you're doing this before August 2025, use the old API.
After August 2025, use the new API.
```

**Good example** (use “old patterns” section):

```markdown
## Current method

Use the v2 API endpoint: `api.example.com/v2/messages`

## Old patterns

<details>
<summary>Legacy v1 API (deprecated 2025-08)</summary>

The v1 API used: `api.example.com/v1/messages`

This endpoint is no longer supported.
</details>
```

The old patterns section provides historical context without cluttering the main content.

### Use consistent terminology

Choose one term and use it throughout the Skill:

**Good - Consistent:**

* Always “API endpoint”
* Always “field”
* Always “extract”

**Bad - Inconsistent:**

* Mix “API endpoint,” “URL,” “API route,” “path”
* Mix “field,” “box,” “element,” “control”
* Mix “extract,” “pull,” “get,” “retrieve”

Consistency helps Claude parse and follow instructions.

## Common patterns

### Template pattern

Provide templates for output format. Match the level of strictness to your needs.

**For strict requirements** (such as API responses or data formats):

````markdown
## Report structure

ALWAYS use this exact template structure:

```markdown
# [Analysis Title]

## Executive summary
[One-paragraph overview of key findings]

## Key findings
- Finding 1 with supporting data
- Finding 2 with supporting data
- Finding 3 with supporting data

## Recommendations
1. Specific actionable recommendation
2. Specific actionable recommendation
```
````

**For flexible guidance** (when adaptation is useful):

````markdown
## Report structure

Here is a sensible default format, but use your best judgment based on the analysis:

```markdown
# [Analysis Title]

## Executive summary
[Overview]

## Key findings
[Adapt sections based on what you discover]

## Recommendations
[Tailor to the specific context]
```

Adjust sections as needed for the specific analysis type.
````

### Examples pattern

For Skills where output quality depends on seeing examples, provide input/output pairs just like in regular prompting:

````markdown
## Commit message format

Generate commit messages following these examples:

**Example 1:**
Input: Added user authentication with JWT tokens
Output:
```
feat(auth): implement JWT-based authentication

Add login endpoint and token validation middleware
```

**Example 2:**
Input: Fixed bug where dates displayed incorrectly in reports
Output:
```
fix(reports): correct date formatting in timezone conversion

Use UTC timestamps consistently across report generation
```

**Example 3:**
Input: Updated dependencies and refactored error handling
Output:
```
chore: update dependencies and refactor error handling

- Upgrade lodash to 4.17.21
- Standardize error response format across endpoints
```

Follow this style: type(scope): brief description, then detailed explanation.
````

Examples convey the desired style and level of detail to Claude more clearly than descriptions alone.

### Conditional workflow pattern

Guide Claude through decision points:

```markdown
## Document modification workflow

1. Determine the modification type:

   **Creating new content?** → Follow "Creation workflow" below
   **Editing existing content?** → Follow "Editing workflow" below

2. Creation workflow:
   - Use docx-js library
   - Build document from scratch
   - Export to .docx format

3. Editing workflow:
   - Unpack existing document
   - Modify XML directly
   - Validate after each change
   - Repack when complete
```

<Tip>
  If workflows become large or complicated with many steps, consider pushing them into separate files and tell Claude to read the appropriate file based on the current task.
</Tip>

## Evaluation and iteration

### Build evaluations first

**Create evaluations BEFORE writing extensive documentation.** This ensures your Skill solves real problems rather than documenting imagined ones.

**Evaluation-driven development:**

1. **Identify gaps:** Run Claude on representative tasks without a Skill. Document specific failures or missing context.
2. **Create evaluations:** Build three scenarios that test these gaps.
3. **Establish baseline:** Measure Claude’s performance without the Skill.
4. **Write minimal instructions:** Create just enough content to address the gaps and pass evaluations.
5. **Iterate:** Run evaluations, compare against baseline, and refine.

This approach ensures you’re solving actual problems rather than anticipating requirements that might never materialize.

**Evaluation structure:**

```json
{
  "skills": ["pdf-processing"],
  "query": "Extract all text from this PDF file and save it to output.txt",
  "files": ["test-files/document.pdf"],
  "expected_behavior": [
    "Successfully reads the PDF file using an appropriate PDF processing library or command-line tool",
    "Extracts text content from all pages in the document without missing any pages",
    "Saves the extracted text to a file named output.txt in a clear, readable format"
  ]
}
```

<Note>
  This example demonstrates a data-driven evaluation with a simple testing rubric. There is not currently a built-in way to run these evaluations. You can create your own evaluation system. Evaluations are your source of truth for measuring Skill effectiveness.
</Note>

### Develop Skills iteratively with Claude

The most effective Skill development process involves Claude itself. Work with one instance of Claude (“Claude A”) to create a Skill that is used by other instances (“Claude B”). Claude A helps you design and refine instructions, whereas Claude B tests them in real tasks. This works because Claude models can both write effective agent instructions and identify what information agents need.

**Creating a new Skill:**

1. **Complete a task without a Skill:** Work through a problem with Claude A using normal prompting. As you work, you’ll naturally provide context, explain preferences, and share procedural knowledge. Notice what information you repeatedly provide.

2. **Identify the reusable pattern:** After completing the task, identify what context you provided that would be useful for similar future tasks.

   **Example:** If you worked through a BigQuery analysis, you might have provided table names, field definitions, filtering rules (such as “always exclude test accounts”), and common query patterns.

3. **Ask Claude A to create a Skill:** “Create a Skill that captures this BigQuery analysis pattern we just used. Include the table schemas, naming conventions, and the rule about filtering test accounts.”

   <Tip>
     Claude models handle the Skill format and structure natively. You don’t need special system prompts or a “writing skills” skill to get Claude to help create Skills. Ask Claude to create a Skill and it generates properly structured `SKILL.md` content with appropriate frontmatter and body content.
   </Tip>

4. **Review for conciseness:** Check that Claude A hasn’t added unnecessary explanations. Ask: “Remove the explanation about what win rate means - Claude already knows that.”

5. **Improve information architecture:** Ask Claude A to organize the content more effectively. For example: “Organize this so the table schema is in a separate reference file. We might add more tables later.”

6. **Test on similar tasks:** Use the Skill with Claude B (a fresh instance with the Skill loaded) on related use cases. Observe whether Claude B finds the right information, applies rules correctly, and handles the task successfully.

7. **Iterate based on observation:** If Claude B struggles or misses something, return to Claude A with specifics: “When Claude used this Skill, it forgot to filter by date for Q4. Should we add a section about date filtering patterns?”

**Iterating on existing Skills:**

The same hierarchical pattern continues when improving Skills. You alternate among:

* **Working with Claude A** (the expert who helps refine the Skill)
* **Testing with Claude B** (the agent using the Skill to perform real work)
* **Observing Claude B’s behavior** and bringing insights back to Claude A

1. **Use the Skill in real workflows:** Give Claude B (with the Skill loaded) actual tasks, not test scenarios.

2. **Observe Claude B’s behavior:** Note where it struggles, succeeds, or makes unexpected choices.

   **Example observation:** “When I asked Claude B for a regional sales report, it wrote the query but forgot to filter out test accounts, even though the Skill mentions this rule.”

3. **Return to Claude A for improvements:** Share the current `SKILL.md` and describe what you observed. Ask: “I noticed Claude B forgot to filter test accounts when I asked for a regional report. The Skill mentions filtering, but maybe it’s not prominent enough?”

4. **Review Claude A’s recommendations:** Claude A might recommend reorganizing to make rules more prominent, using stronger language such as “MUST filter” instead of “always filter,” or restructuring the workflow section.

5. **Apply and test changes:** Update the Skill with Claude A’s refinements, then test again with Claude B on similar requests.

6. **Repeat based on usage:** Continue this observe-refine-test cycle as you encounter new scenarios. Each iteration improves the Skill based on real agent behavior, not assumptions.

**Gathering team feedback:**

1. Share Skills with teammates and observe their usage.
2. Ask: Does the Skill activate when expected? Are instructions clear? What’s missing?
3. Incorporate feedback to address gaps in your own usage patterns.

**Why this approach works:** Claude A identifies agent needs, you provide domain expertise, Claude B reveals gaps through real usage, and iterative refinement improves Skills based on observed behavior rather than assumptions.

### Observe how Claude navigates Skills

As you iterate on Skills, pay attention to how Claude actually uses them in practice. Watch for:

* **Unexpected exploration paths:** Does Claude read files in an order you didn’t anticipate? This might indicate your structure isn’t as intuitive as you thought.
* **Missed connections:** Does Claude fail to follow references to important files? Your links might need to be more explicit or prominent.
* **Overreliance on certain sections:** If Claude repeatedly reads the same file, consider whether that content should be in the main `SKILL.md` instead.
* **Ignored content:** If Claude never accesses a bundled file, it might be unnecessary or poorly signaled in the main instructions.

Iterate based on these observations rather than assumptions. The `name` and `description` in your Skill’s metadata are particularly critical. Claude uses these when determining whether to trigger the Skill in response to the current task. Make sure they clearly describe what the Skill does and when it should be used.

## Anti-patterns to avoid

### Avoid Windows-style paths

Always use forward slashes in file paths, even on Windows:

* ✓ **Good:** `scripts/helper.py`, `reference/guide.md`
* ✗ **Avoid:** `scripts\helper.py`, `reference\guide.md`

Unix-style paths work across all platforms, whereas Windows-style paths cause errors on Unix systems.

### Avoid offering too many options

Don’t present multiple approaches unless necessary:

````markdown
**Bad example: Too many choices** (confusing):
"You can use pypdf, or pdfplumber, or PyMuPDF, or pdf2image, or..."

**Good example: Provide a default** (with escape hatch):
"Use pdfplumber for text extraction:
```python
import pdfplumber
```

For scanned PDFs requiring OCR, use pdf2image with pytesseract instead."
````

## Advanced: Skills with executable code

The following sections focus on Skills that include executable scripts. If your Skill uses only markdown instructions, skip to [Checklist for effective Skills](https://platform.claude.com/docs/en/agents-and-tools/agent-skills/best-practices#checklist-for-effective-skills).

### Solve, don’t defer

When writing scripts for Skills, handle error conditions rather than deferring to Claude.

**Good example: Handle errors explicitly:**

```python
def process_file(path):
    """Process a file, creating it if it doesn't exist."""
    try:
        with open(path) as f:
            return f.read()
    except FileNotFoundError:
        # Create file with default content instead of failing
        print(f"File {path} not found, creating default")
        with open(path, "w") as f:
            f.write("")
        return ""
    except PermissionError:
        # Provide alternative instead of failing
        print(f"Cannot access {path}, using default")
        return ""
```

**Bad example: Defer to Claude:**

```python
def process_file(path):
    # Just fail and let Claude figure it out
    return open(path).read()
```

Also justify and document configuration parameters to avoid “voodoo constants” (Ousterhout’s law). If you don’t know the right value, how will Claude determine it?

**Good example: Self-documenting:**

```python
# HTTP requests typically complete within 30 seconds
# Longer timeout accounts for slow connections
REQUEST_TIMEOUT = 30

# Three retries balances reliability versus speed
# Most intermittent failures resolve by the second retry
MAX_RETRIES = 3
```

**Bad example: Magic numbers:**

```python
TIMEOUT = 47  # Why 47?
RETRIES = 5  # Why 5?
```

### Provide utility scripts

Even if Claude could write a script, pre-made scripts offer advantages:

**Benefits of utility scripts:**

* Are more reliable than generated code
* Save tokens (no need to include code in context)
* Save time (no code generation required)
* Ensure consistency across uses

<Frame>
  ![Bundling executable scripts alongside instruction files](https://platform.claude.com/docs/images/agent-skills-executable-scripts.svg)

  * Bundling executable scripts
  * Files
    * pdf/forms.md
      * Contents of the file
        * If you need to fill out a PDF form, first check
        * to see if the PDF has fillable form fields.
        * Run this script from this file's directory:
        * \`python scripts/check\_fillable\_fields \<file.pdf>\`,
        * and depending on the result go to either the
        * "Fillable fields"
        * or "Non-fillable fields" and follow those
        * instructions.
        * \# Fillable fields If the PDF has fillable form
        * fields:
        * \- Run this script from this file's directory:
        * \`python ./extract\_fields.py
        * \<input.pdf> \<fields.json>\`.
        * ...
      * The highlighted path ./extract\_fields.py refers to the file pdf/extract\_fields.py
    * pdf/extract\_fields.py
      * Contents of the file
        * from pypdf import PdfReader
        * def write\_field\_info(pdf\_path: str, output\_path: str):
        * """Extract form fields from PDF and store as JSON."""
        * reader = PdfReader(pdf\_path)
        * fields = get\_fields(reader)
        * with open(output\_path, "w") as f:
        * json.dump(fields, f)
        * \# ... omitted ...
        * if \_\_name\_\_ == "\_\_main\_\_":
        * if len(sys.argv) != 3:
        * print(f"Usage: python \{sys.argv\[0]} \<pdf\_path> \<output\_json\_path>")
        * sys.exit(1)
        * write\_field\_info(sys.argv\[1], sys.argv\[2])
</Frame>

The preceding diagram shows how executable scripts work alongside instruction files. The instruction file (`forms.md`) references the script, and Claude can run it without loading its contents into context.

**Important distinction:** Make clear in your instructions whether Claude should:

* **Run the script** (most common): “Run `analyze_form.py` to extract fields”
* **Read it as reference** (for complex logic): “See `analyze_form.py` for the field extraction algorithm”

For most utility scripts, execution is preferred because it’s more reliable and efficient. See the following [Runtime environment](https://platform.claude.com/docs/en/agents-and-tools/agent-skills/best-practices#runtime-environment) section for details on how script execution works.

**Example:**

````markdown
## Utility scripts

**analyze_form.py**: Extract all form fields from PDF

```bash
python scripts/analyze_form.py input.pdf > fields.json
```

Output format:
```json
{
  "field_name": {"type": "text", "x": 100, "y": 200},
  "signature": {"type": "sig", "x": 150, "y": 500}
}
```

**validate_boxes.py**: Check for overlapping bounding boxes

```bash
python scripts/validate_boxes.py fields.json
# Returns: "OK" or lists conflicts
```

**fill_form.py**: Apply field values to PDF

```bash
python scripts/fill_form.py input.pdf fields.json output.pdf
```
````

### Use visual analysis

When inputs can be rendered as images, have Claude analyze them:

````markdown
## Form layout analysis

1. Convert PDF to images:
   ```bash
   python scripts/pdf_to_images.py form.pdf
   ```

2. Analyze each page image to identify form fields
3. Claude can see field locations and types visually
````

<Note>
  In this example, you’d need to write the `pdf_to_images.py` script.
</Note>

Claude’s vision capabilities help analyze layouts and structures.

### Create verifiable intermediate outputs

When Claude performs complex, open-ended tasks, it can make mistakes. The “plan-validate-execute” pattern catches errors early by having Claude first create a plan in a structured format, then validate that plan with a script before executing it.

**Example:** Imagine asking Claude to update 50 form fields in a PDF based on a spreadsheet. Without validation, Claude might reference non-existent fields, create conflicting values, miss required fields, or apply updates incorrectly.

**Solution:** Use the workflow pattern shown earlier (PDF form filling), but add an intermediate `changes.json` file that gets validated before applying changes. The workflow becomes: analyze → **create plan file** → **validate plan** → execute → verify.

**Why this pattern works:**

* **Catches errors early:** Validation finds problems before changes are applied.
* **Machine-verifiable:** Scripts provide objective verification.
* **Reversible planning:** Claude can iterate on the plan without touching originals.
* **Clear debugging:** Error messages point to specific problems.

**When to use:** Batch operations, destructive changes, complex validation rules, high-stakes operations.

**Implementation tip:** Make validation scripts verbose with specific error messages such as “Field ‘signature\_date’ not found. Available fields: customer\_name, order\_total, signature\_date\_signed” to help Claude fix issues.

### Package dependencies

Skills run in the code execution environment with platform-specific limitations:

* **claude.ai:** Can install packages from npm and PyPI and pull from GitHub repositories
* **Claude API:** Has no network access and no runtime package installation

List required packages in your `SKILL.md` and verify they’re available in the [Code execution tool](https://platform.claude.com/docs/en/agents-and-tools/tool-use/code-execution-tool) documentation.

### Runtime environment

Skills run in a code execution environment with filesystem access, bash commands, and code execution capabilities. For the conceptual explanation of this architecture, see [The Skills architecture](https://platform.claude.com/docs/en/agents-and-tools/agent-skills/overview#the-skills-architecture) in the overview.

**How this affects your authoring:**

**How Claude accesses Skills:**

1. **Metadata pre-loaded:** At startup, the name and description from all Skills’ YAML frontmatter are loaded into the system prompt.
2. **Files read on-demand:** Claude uses bash Read tools to access `SKILL.md` and other files from the filesystem when needed.
3. **Scripts run efficiently:** Utility scripts can be run through bash without loading their full contents into context. Only the script’s output consumes tokens.
4. **No context penalty for large files:** Reference files, data, or documentation don’t consume context tokens until actually read.

* **File paths matter:** Claude navigates your skill directory like a filesystem. Use forward slashes (`reference/guide.md`), not backslashes.

* **Name files descriptively:** Use names that indicate content: `form_validation_rules.md`, not `doc2.md`.

* **Organize for discovery:** Structure directories by domain or feature.

  * Good: `reference/finance.md`, `reference/sales.md`
  * Bad: `docs/file1.md`, `docs/file2.md`

* **Bundle comprehensive resources:** Include complete API docs, extensive examples, and large datasets. These incur no context penalty until accessed.

* **Prefer scripts for deterministic operations:** Write `validate_form.py` rather than asking Claude to generate validation code.

* **Make execution intent clear:**

  * “Run `analyze_form.py` to extract fields” (execute)
  * “See `analyze_form.py` for the extraction algorithm” (read as reference)

* **Test file access patterns:** Verify Claude can navigate your directory structure by testing with real requests.

**Example:**

* `bigquery-skill/`

  * `SKILL.md` (overview, points to reference files)

  * `reference/`

    * `finance.md` (revenue metrics)
    * `sales.md` (pipeline data)
    * `product.md` (usage analytics)

When the user asks about revenue, Claude reads `SKILL.md`, finds the reference to `reference/finance.md`, and calls bash to read just that file. The `sales.md` and `product.md` files remain on the filesystem, consuming zero context tokens until needed. This filesystem-based model is what makes progressive disclosure possible. Claude can navigate and selectively load exactly what each task requires.

For complete details on the technical architecture, see [How Skills work](https://platform.claude.com/docs/en/agents-and-tools/agent-skills/overview#how-skills-work) in the Skills overview.

### MCP tool references

If your Skill uses MCP (Model Context Protocol) tools, always use fully qualified tool names to avoid “tool not found” errors.

**Format:** `ServerName:tool_name`

**Example:**

```markdown
Use the BigQuery:bigquery_schema tool to retrieve table schemas.
Use the GitHub:create_issue tool to create issues.
```

Where:

* `BigQuery` and `GitHub` are MCP server names
* `bigquery_schema` and `create_issue` are the tool names within those servers

Without the server prefix, Claude might fail to locate the tool, especially when multiple MCP servers are available.

### Avoid assuming tools are installed

Don’t assume packages are available:

````markdown
**Bad example: Assumes installation**:
"Use the pdf library to process the file."

**Good example: Explicit about dependencies**:
"Install required package: `pip install pypdf`

Then use it:
```python
from pypdf import PdfReader
reader = PdfReader("file.pdf")
```"
````

## Technical notes

### YAML frontmatter requirements

The `SKILL.md` frontmatter requires `name` and `description` fields with specific validation rules:

* `name`: Maximum 64 characters, lowercase letters/numbers/hyphens only, no XML tags, no reserved words
* `description`: Maximum 1,024 characters, non-empty, no XML tags

See [Skill structure](https://platform.claude.com/docs/en/agents-and-tools/agent-skills/overview#skill-structure) in Agent Skills for complete structure details.

### Token budgets

Keep the `SKILL.md` body under 500 lines for optimal performance. If your content exceeds this, split it into separate files using the progressive disclosure patterns described earlier. For architectural details, see [How Skills work](https://platform.claude.com/docs/en/agents-and-tools/agent-skills/overview#how-skills-work).

## Checklist for effective Skills

Before sharing a Skill, verify:

### Core quality

* [ ] Description is specific and includes key terms
* [ ] Description includes both what the Skill does and when to use it
* [ ] `SKILL.md` body is under 500 lines
* [ ] Additional details are in separate files (if needed)
* [ ] No time-sensitive information (or in “old patterns” section)
* [ ] Consistent terminology throughout
* [ ] Examples are concrete, not abstract
* [ ] File references are one level deep
* [ ] Progressive disclosure used appropriately
* [ ] Workflows have clear steps

### Code and scripts

* [ ] Scripts solve problems rather than defer to Claude
* [ ] Error handling is explicit and helpful
* [ ] No “voodoo constants” (all values justified)
* [ ] Required packages listed in instructions and verified as available
* [ ] Scripts have clear documentation
* [ ] No Windows-style paths (all forward slashes)
* [ ] Validation/verification steps for critical operations
* [ ] Feedback loops included for quality-critical tasks

### Testing

* [ ] At least three evaluations created
* [ ] Tested with Haiku, Sonnet, and Opus
* [ ] Tested with real usage scenarios
* [ ] Team feedback incorporated (if applicable)

## Next steps

<CardGroup cols={2}>
  <Card title="Get started with Agent Skills" icon="rocket" href="https://platform.claude.com/docs/en/agents-and-tools/agent-skills/quickstart">
    Create your first Skill
  </Card>

  <Card title="Use Skills in Claude Code" icon="terminal" href="https://code.claude.com/docs/en/skills">
    Create and manage Skills in Claude Code
  </Card>

  <Card title="Use Skills with the API" icon="code" href="https://platform.claude.com/docs/en/build-with-claude/skills-guide">
    Upload and use Skills programmatically
  </Card>
</CardGroup>