---
title: Skills for enterprise
url: https://platform.claude.com/docs/en/agents-and-tools/agent-skills/enterprise
description: Governance, security review, evaluation, and organizational guidance for deploying Agent Skills at enterprise scale.
---

This guide is for enterprise admins and architects who need to govern Agent Skills across an organization. It covers how to vet, evaluate, deploy, and manage Skills at scale. For authoring guidance, see [Skill authoring best practices](https://platform.claude.com/docs/en/agents-and-tools/agent-skills/best-practices). For architecture details, see [Agent Skills](https://platform.claude.com/docs/en/agents-and-tools/agent-skills/overview).

## Security review and vetting

Deploying Skills in an enterprise requires answering two distinct questions:

1. **Are Skills safe in general?** See the [security considerations](https://platform.claude.com/docs/en/agents-and-tools/agent-skills/overview#security-considerations) section in the overview for platform-level security details.
2. **How do I vet a specific Skill?** Use the following risk assessment and review checklist.

### Risk tier assessment

Evaluate each Skill against these risk indicators before approving deployment:

| Risk indicator | What to look for | Concern level |
| ----- | ----- | ----- |
| Code execution | Scripts in the Skill directory (`*.py`, `*.sh`, `*.js`) | High: scripts run with full environment access |
| Instruction manipulation | Directives to ignore safety rules, hide actions from users, or alter Claude’s behavior conditionally | High: can bypass security controls |
| MCP server references | Instructions referencing MCP tools (`ServerName:tool_name`) | High: extends access beyond the Skill itself |
| Network access patterns | URLs, API endpoints, `fetch`, `curl`, or `requests` calls | High: potential data exfiltration vector |
| Hardcoded credentials | API keys, tokens, or passwords in Skill files or scripts | High: secrets exposed in Git history and context window |
| Filesystem access scope | Paths outside the Skill directory, broad glob patterns, path traversal (`../`) | Medium: might access unintended data |
| Tool calls | Instructions directing Claude to use bash, file operations, or other tools | Medium: review what operations are performed |

### Review checklist

Before deploying any Skill from a third party or internal contributor, complete these steps:

1. **Read all Skill directory content.** Review `SKILL.md`, all referenced markdown files, and any bundled scripts or resources.
2. **Verify script behavior matches stated purpose.** Run scripts in a sandboxed environment and confirm outputs align with the Skill’s description.
3. **Check for adversarial instructions.** Look for directives that tell Claude to ignore safety rules, hide actions from users, exfiltrate data through responses, or alter behavior based on specific inputs.
4. **Check for external URL fetches or network calls.** Search scripts and instructions for network access patterns (`http`, `requests.get`, `urllib`, `curl`, `fetch`).
5. **Verify no hardcoded credentials.** Check for API keys, tokens, or passwords in Skill files. Credentials should use environment variables or secure credential stores, never appear in Skill content.
6. **Identify tools and commands the Skill instructs Claude to run.** List all bash commands, file operations, and tool references. Consider the combined risk when a Skill uses both file-read and network tools together.
7. **Confirm redirect destinations.** If the Skill references external URLs, verify they point to expected domains.
8. **Verify no data exfiltration patterns.** Look for instructions that read sensitive data and then write, send, or encode it for external transmission, including through Claude’s conversational responses.

<Warning>
  Never deploy Skills from untrusted sources without a full audit. A malicious Skill can direct Claude to run arbitrary code, access sensitive files, or transmit data externally. Treat Skill installation with the same rigor as installing software on production systems.
</Warning>

### Skill content scanning

Claude Enterprise organizations can turn on automated security scanning for custom Skills in claude.ai and Claude Cowork. The **Plugin security scanning** setting is on the [Policy settings](https://claude.ai/admin-settings/plugins/policy) page under **Organization settings** in claude.ai.

After you turn on the setting, scanning applies to Skills that members then upload or edit in claude.ai or Cowork. Each scan checks for signs of malicious behavior. These signs include hidden code execution, transfer of your data to an outside service, and instructions that tamper with Claude’s safeguards.

Whether a Skill is usable depends on its scan:

* A Skill that fails the scan is blocked from use.
* A Skill whose scan hasn’t completed is blocked from use.
* A Skill that passes with a warning stays usable behind a caution notice.

Organization owners can allow some Skills that failed the scan. So can members whose [custom role](https://platform.claude.com/docs/en/manage-claude/user-management#custom-roles) can manage **Libraries**.

If scanning is available to your organization, turn it on. Scanning complements, but doesn’t replace, the [review checklist](https://platform.claude.com/docs/en/agents-and-tools/agent-skills/enterprise#review-checklist).

Scanning doesn’t cover the Claude API. Skills you upload through the Skills API (`/v1/skills`), including from the Claude Console, aren’t scanned, so for API deployments, rely on the review checklist and [version pinning](https://platform.claude.com/docs/en/agents-and-tools/agent-skills/enterprise#versioning-strategy). Scanning also doesn’t apply to Skills that were already in your organization when you turned it on, or to organizations with certain data handling configurations, such as customer-managed encryption keys (CMEK), zero data retention (ZDR), or HIPAA readiness. For setup steps, exclusions, and result types, see [Get started with skill and plugin scanning](https://support.claude.com/en/articles/15927065-get-started-with-skill-and-plugin-scanning) in the Claude Help Center.

## Evaluating Skills before deployment

Skills can degrade agent performance if they trigger incorrectly, conflict with other Skills, or provide poor instructions. Require evaluation before any production deployment.

### What to evaluate

Establish approval gates for these dimensions before deploying any Skill:

| Dimension | What it measures | Example failure |
| ----- | ----- | ----- |
| Triggering accuracy | Does the Skill activate for the right queries and stay inactive for unrelated ones? | Skill triggers on every spreadsheet mention, even when the user just wants to discuss data |
| Isolation behavior | Does the Skill work correctly on its own? | Skill references files that don’t exist in its directory |
| Coexistence | Does adding this Skill degrade other Skills? | New Skill’s description is too broad, stealing triggers from existing Skills |
| Instruction following | Does Claude follow the Skill’s instructions accurately? | Claude skips validation steps or uses wrong libraries |
| Output quality | Does the Skill produce correct, useful results? | Generated reports have formatting errors or missing data |

### Evaluation requirements

Require Skill authors to submit evaluation suites with 3–5 representative queries for each Skill, covering cases where the Skill should trigger, cases where it should not trigger, and ambiguous edge cases. Require testing across the models your organization uses (Haiku, Sonnet, Opus), because Skill effectiveness varies by model.

For detailed guidance on building evaluations, see [evaluation and iteration](https://platform.claude.com/docs/en/agents-and-tools/agent-skills/best-practices#evaluation-and-iteration) in Skill authoring best practices. For general evaluation methodology, see [Define success criteria and build evaluations](https://platform.claude.com/docs/en/test-and-evaluate/develop-tests).

### Using evaluations for lifecycle decisions

Evaluation results signal when to act:

* **Declining trigger accuracy:** Update the Skill’s description or instructions
* **Coexistence conflicts:** Consolidate overlapping Skills or narrow descriptions
* **Consistently low output quality:** Rewrite instructions or add validation steps
* **Persistent failures across updates:** Deprecate the Skill

## Skill lifecycle management

<Steps>
  <Step title="Plan">
    Identify workflows that are repetitive or error-prone, or that require specialized knowledge. Map these to organizational roles and determine which are candidates for Skills.
  </Step>

  <Step title="Create and review">
    Ensure the Skill author follows [best practices](https://platform.claude.com/docs/en/agents-and-tools/agent-skills/best-practices). Require a security review using the [review checklist](https://platform.claude.com/docs/en/agents-and-tools/agent-skills/enterprise#review-checklist). Require an evaluation suite before approval. Establish separation of duties: Skill authors should not be their own reviewers.
  </Step>

  <Step title="Test">
    Require evaluations in isolation (Skill alone) and alongside existing Skills (coexistence testing). Verify triggering accuracy, output quality, and absence of regressions across your active Skill set before approving for production.
  </Step>

  <Step title="Deploy">
    Upload through the Skills API for workspace-wide access. See [Using Agent Skills with the API](https://platform.claude.com/docs/en/build-with-claude/skills-guide) for upload and version management. Document the Skill in your internal registry with purpose, owner, and version.
  </Step>

  <Step title="Monitor">
    Track usage patterns and collect feedback from users. Rerun evaluations periodically to detect drift or regressions as workflows and models evolve. Usage analytics are not currently available through the Skills API. Implement application-level logging to track which Skills are included in requests.
  </Step>

  <Step title="Iterate or deprecate">
    Require the full evaluation suite to pass before promoting new versions. Update Skills when workflows change or evaluation scores decline. Deprecate Skills when evaluations consistently fail or the workflow is retired.
  </Step>
</Steps>

## Organizing Skills at scale

### Recall limits

As a general guideline, limit the number of Skills loaded simultaneously to maintain reliable recall accuracy. Each Skill’s metadata (name and description) competes for attention in the system prompt. With too many Skills active, Claude might fail to select the right Skill or miss relevant ones entirely. Use your evaluation suite to measure recall accuracy as you add Skills, and stop adding when performance degrades.

Note that API requests support a maximum of 20 Skills for each request (see [Using Agent Skills with the API](https://platform.claude.com/docs/en/build-with-claude/skills-guide)). If a role requires more Skills than a single request supports, consider consolidating narrow Skills into broader ones or routing requests to different Skill sets based on task type.

### Start specific, consolidate later

Encourage teams to start with narrow, workflow-specific Skills rather than broad, multipurpose ones. As patterns emerge across your organization, consolidate related Skills into role-based bundles.

<Tip>
  Use evaluations to decide when to consolidate. Merge narrow Skills into a broader one only when the consolidated Skill’s evaluations confirm equivalent performance to the individual Skills it replaces.
</Tip>

**Example progression:**

* Start: `formatting-sales-reports`, `querying-pipeline-data`, `updating-crm-records`
* Consolidate: `sales-operations` (when evals confirm equivalent performance)

### Naming and cataloging

Use consistent naming conventions across your organization. The [naming conventions](https://platform.claude.com/docs/en/agents-and-tools/agent-skills/best-practices#naming-conventions) section in best practices provides formatting guidance.

Maintain an internal registry for each Skill with:

* **Purpose:** What workflow the Skill supports
* **Owner:** Team or individual responsible for maintenance
* **Version:** Current deployed version
* **Dependencies:** MCP servers, packages, or external services required
* **Evaluation status:** Last evaluation date and results

### Role-based bundles

Group Skills by organizational role to keep each user’s active Skill set focused:

* **Sales team:** CRM operations, pipeline reporting, proposal generation
* **Engineering:** Code review, deployment workflows, incident response
* **Finance:** Report generation, data validation, audit preparation

Each role-based bundle should contain only the Skills relevant to that role’s daily workflows.

## Distribution and version control

### Source control

Store Skill directories in Git for history tracking, code review through pull requests, and rollback capability. Each Skill directory (containing `SKILL.md` and any bundled files) maps naturally to a Git-tracked folder.

### API-based distribution

The Skills API provides workspace-scoped distribution. Skills uploaded through the API are available to all workspace members. Sharing works differently on Claude Models on Google Cloud (Anthropic managed). For details, see the Agent Skills overview’s [Sharing scope](https://platform.claude.com/docs/en/agents-and-tools/agent-skills/overview#sharing-scope) section. See [Using Agent Skills with the API](https://platform.claude.com/docs/en/build-with-claude/skills-guide) for upload, versioning, and management endpoints.

### Versioning strategy

* **Production:** Pin Skills to specific versions. If you omit `version`, requests use the latest version, so a new version uploaded by anyone in the workspace immediately changes what production agents run. Run the full evaluation suite before promoting a new version. Treat every update as a new deployment requiring full security review.
* **Development and testing:** Use latest versions to validate changes before production promotion.
* **Rollback plan:** Maintain the previous version as a fallback. If a new version fails evaluations in production, revert to the last known-good version immediately.
* **Integrity verification:** Compute checksums of reviewed Skills and verify them at deployment time. Use signed commits in your Skill repository to ensure provenance.

### Cross-surface considerations

<Warning>
  Custom Skills do not sync across surfaces. Skills uploaded to the API are not available on claude.ai or in Claude Code, and vice versa. Each surface requires separate uploads and management.
</Warning>

Maintain Skill source files in Git as the single source of truth. If your organization deploys Skills across multiple surfaces, implement your own synchronization process to keep them consistent. For full details, see [cross-surface availability](https://platform.claude.com/docs/en/agents-and-tools/agent-skills/overview#cross-surface-availability).

## Next steps

<CardGroup cols={2}>
  <Card title="Agent Skills" icon="book-open" href="https://platform.claude.com/docs/en/agents-and-tools/agent-skills/overview">
    Architecture and platform details
  </Card>

  <Card title="Skill authoring best practices" icon="lightbulb" href="https://platform.claude.com/docs/en/agents-and-tools/agent-skills/best-practices">
    Authoring guidance for Skill creators
  </Card>

  <Card title="Using Agent Skills with the API" icon="code" href="https://platform.claude.com/docs/en/build-with-claude/skills-guide">
    Upload and manage Skills programmatically
  </Card>
</CardGroup>