---
title: Claude API skill
url: https://platform.claude.com/docs/en/agents-and-tools/agent-skills/claude-api-skill
description: An open-source Agent Skill that provides Claude with up-to-date API reference material, SDK documentation, and best practices for building applications with the Claude API and Claude Managed Agents.
---

The `claude-api` skill is an open-source [Agent Skill](https://platform.claude.com/docs/en/agents-and-tools/agent-skills/overview) that provides Claude with detailed, up-to-date reference material for building applications on two Anthropic surfaces:

* **Messages API:** The primary surface for single requests, streaming chat, tool use, batch processing, prompt caching, structured outputs, and custom agent loops
* **Claude Managed Agents (beta):** An Anthropic-hosted surface for server-managed stateful agents with Anthropic-hosted tool execution, persistent agent configs, and per-session sandboxes

It covers eight programming languages for both the Messages API and Managed Agents: Python, TypeScript, C#, Go, Java, PHP, Ruby, and cURL.

The skill comes bundled with [Claude Code](https://code.claude.com/docs/en/overview) and is also available in the open-source [Anthropic skills repository](https://github.com/anthropics/skills), where you can install it in any environment that supports Agent Skills.

The skill uses [progressive disclosure](https://platform.claude.com/docs/en/agents-and-tools/agent-skills/overview#how-skills-work) to keep context efficient: Claude loads only the documentation relevant to your project’s language, surface (Messages API or Managed Agents), and the specific task at hand (tool use, streaming, batches, and so on), rather than loading everything at once.

## What the skill provides

When triggered, the skill equips Claude with:

**For the Messages API:**

* **Language-specific SDK documentation:** Installation, quick start, common patterns, and error handling for your project’s language
* **Tool use guidance:** Language-specific examples and [conceptual foundations](https://platform.claude.com/docs/en/agents-and-tools/tool-use/overview) for function calling, including the beta tool runner where available
* **Streaming patterns:** Implementation details for building chat UIs and handling incremental display
* **Batch processing:** Offline batch processing at 50 percent cost
* **Prompt caching:** Prefix-stability design, breakpoint placement, and silent-invalidator audit
* **Model migration:** Step-by-step guidance for [migrating to a newer Claude model](https://platform.claude.com/docs/en/agents-and-tools/agent-skills/claude-api-skill#migrating-to-a-newer-claude-model), including breaking changes and behavior shifts, available through the `/claude-api migrate` subcommand
* **Preserved thinking migration:** Finding, measuring, and fixing the history edits that invalidate `thinking` blocks, available through the `/claude-api preserved-thinking-migration` subcommand
* **User profile setup:** Changing your code to [create user profiles and attribute requests](https://platform.claude.com/docs/en/manage-claude/user-profiles/attribute-requests) for the end customers who use Claude through your product, available through the `/claude-api user-profiles` subcommand of the skill bundled with the latest version of Claude Code
* **Customer ZDR eligibility:** Writing code to [check which end customers are eligible](https://platform.claude.com/docs/en/manage-claude/user-profiles/check-eligibility) for zero data retention (ZDR), available through the `/claude-api customer-zdr-eligibility` subcommand
* **Current model information:** Model IDs, context window sizes, and pricing
* **Common pitfalls:** Detailed guidance on avoiding frequent mistakes when integrating with the API

The `customer-zdr-eligibility` subcommand needs the latest version of Claude Code. It isn’t available when Claude Code runs through a cloud platform or a [Claude apps gateway](https://code.claude.com/docs/en/claude-apps-gateway) or when telemetry is off.

**For Managed Agents (beta):**

* **Onboarding flow:** An interview-driven walkthrough for setting up a new Managed Agent, available through the `/claude-api managed-agents-onboard` subcommand
* **Security guide check:** A read-only check of an agent’s settings against [Secure your Managed Agents deployment](https://platform.claude.com/docs/en/managed-agents/secure-deployment), available through the `/claude-api managed-agents-secure` subcommand of the skill bundled with Claude Code
* **Language-specific Managed Agents docs:** Creating persistent agents, starting sessions, streaming events, and handling tool confirmations for Python, TypeScript, C#, Go, Java, PHP, Ruby, and cURL
* **Client patterns:** Lossless stream reconnect, `processed_at` queued/processed gate, interrupt handling, file-mount pitfalls, and credential handling
* **Deployment constraints:** Which platforms support Managed Agents, and the Messages API with tool use as the alternative on platforms that don’t

## When the skill activates

The skill activates in two ways:

**Automatic activation** occurs when:

* Your code imports an Anthropic SDK (`anthropic` for Python, `@anthropic-ai/sdk` for TypeScript/JavaScript)
* You ask Claude to help build, debug, or optimize something with the Claude API, an Anthropic SDK, or Managed Agents
* You add, modify, or tune a Claude feature in a file (prompt caching, adaptive thinking, compaction, tool use, batch, files, citations, memory) or a model reference

**Manual invocation** occurs when you type `/claude-api` (with optional subcommand or prose) in any environment where the skill is installed.

The skill does not activate for general programming tasks, ML/data-science work, or code that imports other AI SDKs (such as OpenAI).

## Supported languages

The skill detects your project’s language automatically by examining project files (for example, `requirements.txt` for Python, `tsconfig.json` for TypeScript, `go.mod` for Go) and loads the appropriate documentation.

| Language | Messages API SDK | Tool runner | Managed Agents |
| ----- | ----- | ----- | ----- |
| Python | Yes | Yes (beta) | Yes (beta) |
| TypeScript | Yes | Yes (beta) | Yes (beta) |
| C# | Yes | Yes (beta) | Yes (beta) |
| Go | Yes | Yes (beta) | Yes (beta) |
| Java | Yes | Yes (beta) | Yes (beta) |
| PHP | Yes | Yes (beta) | Yes (beta) |
| Ruby | Yes | Yes (beta) | Yes (beta) |
| cURL | Yes | N/A | Yes (beta) |

If your project uses multiple languages, Claude asks which one applies. For unsupported languages (Rust, Swift, C++), the skill provides cURL/raw HTTP examples.

## How to use the skill

### In Claude Code (bundled)

The skill ships with [Claude Code](https://code.claude.com/docs/en/overview) and requires no installation. When you ask Claude to help build something with the Claude API, or when your project already imports an Anthropic SDK, the skill activates automatically.

You can also invoke it directly:

Use this skill in Claude Code

```text
/claude-api
```

For more about how bundled skills work in Claude Code, see the [Claude Code skills documentation](https://code.claude.com/docs/en/skills#bundled-skills).

### From the skills repository

The skill source is available in the [Anthropic skills repository](https://github.com/anthropics/skills). You can install it using the `npx` command:

```bash
npx skills add https://github.com/anthropics/skills --skill claude-api
```

Or ask Claude Code to install it as a [Claude Code plugin](https://code.claude.com/docs/en/plugins):

Let Claude Code install this for you

```text
Install the claude-api plugin from the anthropics/skills plugin marketplace
```

<Accordion title="Manual install commands">
  ```text wrap
  /plugin marketplace add anthropics/skills
  /plugin install claude-api@anthropic-agent-skills
  ```
</Accordion>

## Migrating to a newer Claude model

To migrate a codebase to a newer Claude model, run the skill’s `migrate` subcommand:

Let Claude Code migrate your code for you

```text
/claude-api migrate this project to the latest Claude Opus model
```

To migrate part of a project, name the scope in your prompt:

Migrate one directory

```text
/claude-api migrate everything under src/ to the latest Claude Opus model
```

Migrate specific files

```text
/claude-api migrate apps/api.py and apps/worker.py to the latest Claude Opus model
```

If the scope is unclear, such as when you name only the target model, the skill asks before it edits. Choose the entire working directory, a subdirectory, or a list of files. The question is the same for Messages API and Managed Agents code.

As it edits, the skill explains what it changes and why. It finishes with a checklist of what to verify yourself, typically integration tests, prompts that control length, and new cost and rate limit baselines.

A migration covers:

* **Model ID swaps**, including typed SDK constants (`Model.CLAUDE_OPUS_4_8` → `Model.CLAUDE_OPUS_5_5`) across all supported languages, and classifying each file as a caller, a model definer, or an opaque string reference before editing

* **Cloud platform detection**, preserving platform-specific model ID formats (for example, the `anthropic.` prefix on Amazon Bedrock) and skipping changes for features that are unavailable on partner-operated platforms

* **Breaking parameter changes**, such as removing `temperature`, `top_p`, and `top_k` for Claude Opus 4.8 and Claude Opus 4.7, and converting `thinking: {type: "enabled", budget_tokens: N}` to `thinking: {type: "adaptive"}`

* **Prefill replacement**, converting assistant-message prefill patterns to [structured outputs](https://platform.claude.com/docs/en/build-with-claude/structured-outputs) where applicable

* **Beta header cleanup**, removing beta headers that the target model doesn’t require (for example, `effort-2025-11-24`, `fine-grained-tool-streaming-2025-05-14`, `interleaved-thinking-2025-05-14`) and switching back from `client.beta.messages.create()` (go: `client.Beta.Messages.New()`; java: `client.beta().messages().create()`; csharp: `client.Beta.Messages.Create()`; php: `$client->beta->messages->create()`) to `client.messages.create()` (go: `client.Messages.New()`; java: `client.messages().create()`; csharp: `client.Messages.Create()`; php: `$client->messages->create()`)

* **Effort calibration**, recommending an `output_config.effort` starting point for the target model (for example, the default `high` on Claude Opus 5, and `xhigh` for coding and agentic use cases on Claude Opus 4.8 and Claude Opus 4.7)

* **Prompt-behavior tuning**, flagging length-control, tool-triggering, subagent, and instruction-following prompts that might behave differently on the target model

* **Silent default handling**, opting back into thinking summarization (`thinking.display: "summarized"`) when reasoning is surfaced to users on Claude Opus 4.8 and Claude Opus 4.7

* **Refusal handling**, adding a check for `stop_reason: "refusal"` before reading response content, and updating fallback code written against earlier preview shapes

* **Fallback setup**, adding code that retries refused requests with [server-side fallback](https://platform.claude.com/docs/en/build-with-claude/refusals-and-fallback/server-side-fallback) (typically `fallbacks: "default"`), the [SDK middleware](https://platform.claude.com/docs/en/build-with-claude/refusals-and-fallback/client-side-fallback), or a [fallback credit](https://platform.claude.com/docs/en/build-with-claude/fallback-credit), for these target models:

  * Claude Fable 5.2, Claude Fable 5.1, and Claude Fable 5
  * Claude Opus 5.6, Claude Opus 5.5, and Claude Opus 5
  * Claude Sonnet 5.6 and Claude Sonnet 5.5

For the full list of changes that each of the latest models needs, see [Migration guides](https://platform.claude.com/docs/en/about-claude/models/migration-guide).

## Checking an integration for preserved thinking

[Preserved thinking](https://platform.claude.com/docs/en/build-with-claude/preserved-thinking) keeps a `thinking` block valid only while the `system` prompt, `tools`, and messages before it stay unchanged. To find and fix the places where your code edits that history, open the repository that builds your requests and invoke the `preserved-thinking-migration` subcommand:

Let Claude Code check your code for you

```text
/claude-api preserved-thinking-migration
```

The skill works through five steps:

1. **Scope:** Checks whether your integration is affected, then sends three test requests to confirm that the API reports a deliberate edit.
2. **Find:** Captures a few of your own multi-turn sessions, diffs consecutive requests, and lists each place your code edits the prefix.
3. **Measure:** Replays the sessions with `"drop_block"` and reports which conversations lose `thinking` blocks, at which turn, and why.
4. **Fix:** Replaces each edit with the matching pattern in [Change tools or instructions without failing the prefix check](https://platform.claude.com/docs/en/build-with-claude/preserved-thinking/change-tools-or-instructions), and measures again after each one.
5. **Report:** Summarizes each cause, the change made for it, and the counts before and after.

If your project has an eval, the skill also compares scores and token usage with and without dropped `thinking` blocks.

The test requests and replays are real Messages API requests, billed at the model’s normal rates. Each replay requests only a few output tokens and sets `tool_choice` to `none`, so no tool runs. The skill states the cost and asks for your approval before it sends them.

## Setting up a Managed Agent

To scaffold a new Managed Agent, invoke the `managed-agents-onboard` subcommand:

Let Claude Code set up your agent for you

```text
/claude-api managed-agents-onboard
```

The skill runs an interview that walks you through the Managed Agents mental model (Agent configs versus Sessions), templates an agent config, configures environments and tools, sets up the session loop, and emits runnable code for your language. The skill also covers the mandatory **Agent (once) → Session (every run)** flow: `model`, `system`, and `tools` live on the agent, never on the session, and you create each agent once and reference it by ID.

Managed Agents requires the `managed-agents-2026-04-01` beta header, which the SDK sets automatically for all `client.beta.agents.*`, `client.beta.environments.*`, `client.beta.sessions.*`, and `client.beta.vaults.*` calls.

## Checking a Managed Agents deployment

To compare an agent’s settings with the guide [Secure your Managed Agents deployment](https://platform.claude.com/docs/en/managed-agents/secure-deployment), invoke the `managed-agents-secure` subcommand of the skill bundled with Claude Code:

Let Claude Code check your agent against the security guide

```text
/claude-api managed-agents-secure
```

Add the agent’s ID after the subcommand, or the skill asks for it. The skill fetches the guide, then reads the agent, its recent sessions and [scheduled deployments](https://platform.claude.com/docs/en/managed-agents/scheduled-deployments), and the environments and vaults they use. Unless you ask it not to, it also searches the current folder’s files for text that looks like a secret key. It lists only the names of matching files. It changes nothing. The report lists each setting to change with its recommended value, the questions only you can answer, and what it did not read.

The skill reads the agent with the `ant` CLI, so first set up the CLI for the agent’s workspace, as the [CLI quickstart](https://platform.claude.com/docs/en/cli-sdks-libraries/cli/quickstart) shows. It needs a current version of Claude Code; run `claude update` to upgrade.

## Example usage

Here are examples of tasks the skill helps Claude handle:

**Building a chat application:**

Let Claude Code build this for you

```text
Build a streaming chat UI with the Claude API in TypeScript
```

**Migrating an existing project:**

Let Claude Code migrate your code for you

```text
/claude-api migrate this code base to the latest Claude Opus model and re-tune effort
```

**Onboarding a new Managed Agent:**

Let Claude Code set up your agent for you

```text
/claude-api managed-agents-onboard
```

In each case, the skill loads the relevant language-specific documentation and guides Claude through the implementation using current API patterns and best practices.

## Next steps

<CardGroup cols={2}>
  <Card title="Agent Skills" icon="graduation-cap" href="https://platform.claude.com/docs/en/agents-and-tools/agent-skills/overview">
    Learn about how Agent Skills work and the progressive disclosure model
  </Card>

  <Card title="Client SDKs" icon="code" href="https://platform.claude.com/docs/en/cli-sdks-libraries/overview">
    Browse the official Anthropic SDKs for all supported languages
  </Card>

  <Card title="Skills repository" icon="github-logo" href="https://github.com/anthropics/skills">
    Explore the public Anthropic skills repository on GitHub
  </Card>
</CardGroup>
